---
title: Batches
url: https://platform.claude.com/docs/en/api/messages/batches
---

# Batches

## Create a Message Batch

**POST** `/v1/messages/batches`

Send a batch of Message creation requests.

The Message Batches API can be used to process multiple Messages API requests at once. Once a Message Batch is created, it begins processing immediately. Batches can take up to 24 hours to complete.

Learn more about the Message Batches API in our [user guide](https://platform.claude.com/docs/en/build-with-claude/batch-processing?sdk=http)

### Headers

- `"anthropic-version": optional string`

  The version of the Claude API you want to use.

  Read more about versioning and our version history [here](https://platform.claude.com/docs/en/api/versioning?sdk=http).

- `"anthropic-user-profile-id": optional string`

  The user profile ID to attribute the requests in this batch to. Use when acting on behalf of a party other than your organization. Applies to every request in the batch; an individual request whose `user_profile_id` body field conflicts with this header is errored.

- `"anthropic-workspace-id": optional string`

  Optional header to select the Workspace for this request. The value is a Workspace ID (for example, `wrkspc_011CZkZaBF1tNoB5wlCeusgy`).

  Only needed for credentials that can act on more than one Workspace. A credential that belongs to a specific Workspace may omit it; if sent, it must match that Workspace.

### Body parameters

- `requests: array of object`

  List of requests for prompt completion. Each is an individual request to create a Message.

  minItems: 1, maxItems: 100000

  - `custom_id: string`

    Developer-provided ID created for each request in a Message Batch. Useful for matching results to requests, as results may be given out of request order.

    Must be unique for each request within the Message Batch.

    minLength: 1, maxLength: 64, pattern: ^[a-zA-Z0-9_-]{1,64}$

  - `params: object`

    Messages API creation parameters for the individual request.

    See the [Messages API reference](https://platform.claude.com/docs/en/api/messages?sdk=http) for full documentation on available parameters.

    - `max_tokens: number`

      The maximum number of tokens to generate before stopping.

      Note that our models may stop _before_ reaching this maximum. The limit applies to each call to the requested model. A request that uses server tools can call the model more than once, so `usage.output_tokens` can exceed `max_tokens`.

      Set to `0` to populate the [prompt cache](https://platform.claude.com/docs/en/build-with-claude/prompt-caching?sdk=http#pre-warming-the-cache) without generating a response.

      Different models have different maximum values for this parameter.  See [models](https://platform.claude.com/docs/en/about-claude/models/overview?sdk=http) for details.

      minimum: 0

    - `messages: array of MessageParam`

      Input messages.

      Our models are trained to operate on alternating `user` and `assistant` conversational turns. When creating a new `Message`, you specify the prior conversational turns with the `messages` parameter, and the model then generates the next `Message` in the conversation. Consecutive `user` or `assistant` turns in your request will be combined into a single turn.

      Each input message must be an object with a `role` and `content`. You can specify a single `user`-role message, or you can include multiple `user` and `assistant` messages.

      If the final message uses the `assistant` role, the response content will continue immediately from the content in that message. This can be used to constrain part of the model's response. This is called prefill. On models that don't support prefill, creating a message that ends with a partial `assistant` response returns a 400 error. See [Prefill not supported](https://platform.claude.com/docs/en/api/errors?sdk=http#prefill-not-supported).

      Example with a single `user` message:

      ```json
      [{"role": "user", "content": "Hello, Claude"}]
      ```

      Example with multiple conversational turns:

      ```json
      [
        {"role": "user", "content": "Hello there."},
        {"role": "assistant", "content": "Hi, I'm Claude. How can I help you?"},
        {"role": "user", "content": "Can you explain LLMs in plain English?"},
      ]
      ```

      Example with a partially-filled response from Claude, for models that support prefill:

      ```json
      [
        {"role": "user", "content": "What's the Greek name for Sun? (A) Sol (B) Helios (C) Sun"},
        {"role": "assistant", "content": "The best answer is ("},
      ]
      ```

      Each input message `content` may be either a single `string` or an array of content blocks, where each block has a specific `type`. Using a `string` for `content` is shorthand for an array of one content block of type `"text"`. The following input messages are equivalent:

      ```json
      {"role": "user", "content": "Hello, Claude"}
      ```

      ```json
      {"role": "user", "content": [{"type": "text", "text": "Hello, Claude"}]}
      ```

      See [input examples](https://platform.claude.com/docs/en/build-with-claude/working-with-messages?sdk=http).

      Note that if you want to include a [system prompt](https://platform.claude.com/docs/en/build-with-claude/prompt-engineering/claude-prompting-best-practices?sdk=http#give-claude-a-role), you can use the top-level `system` parameter.

      There is a limit of 100,000 messages in a single request.

      - `UserMessageParam object`

        - `content: MessageContentParam`

          - `string`

          - `array of ContentBlockParam`

            - `TextBlockParam object`

              - `type: "text"`

              - `text: string`

                minLength: 1

              - `cache_control: optional CacheControlEphemeral or null`

                Create a cache control breakpoint at this content block.

                - `type: "ephemeral"`

                - `ttl: optional "5m" or "1h"`

                  The time-to-live for the cache control breakpoint.

                  This may be one the following values:

                  - `5m`: 5 minutes
                  - `1h`: 1 hour

                  Defaults to `5m`. See [prompt caching pricing](https://platform.claude.com/docs/en/build-with-claude/prompt-caching?sdk=http) for details.

                  - `"5m"`

                  - `"1h"`

              - `citations: optional array of TextCitationParam or null`

                - `CitationCharLocationParam object`

                  - `type: "char_location"`

                  - `cited_text: string`

                  - `document_index: number`

                    minimum: 0

                  - `document_title: string or null`

                    minLength: 1, maxLength: 500

                  - `end_char_index: number`

                  - `start_char_index: number`

                    minimum: 0

                - `CitationPageLocationParam object`

                  - `type: "page_location"`

                  - `cited_text: string`

                  - `document_index: number`

                    minimum: 0

                  - `document_title: string or null`

                    minLength: 1, maxLength: 500

                  - `end_page_number: number`

                  - `start_page_number: number`

                    minimum: 1

                - `CitationContentBlockLocationParam object`

                  - `type: "content_block_location"`

                  - `cited_text: string`

                    The full text of the cited block range, concatenated.

                    Always equals the contents of `content[start_block_index:end_block_index]` joined together. The text block is the minimal citable unit; this field is never a substring of a single block. Not counted toward output tokens, and not counted toward input tokens when sent back in subsequent turns.

                  - `document_index: number`

                    minimum: 0

                  - `document_title: string or null`

                    minLength: 1, maxLength: 500

                  - `end_block_index: number`

                    Exclusive 0-based end index of the cited block range in the source's `content` array.

                    Always greater than `start_block_index`; a single-block citation has `end_block_index = start_block_index + 1`.

                  - `start_block_index: number`

                    0-based index of the first cited block in the source's `content` array.

                    minimum: 0

                - `CitationWebSearchResultLocationParam object`

                  - `type: "web_search_result_location"`

                  - `cited_text: string`

                  - `encrypted_index: string`

                  - `title: string or null`

                    minLength: 1, maxLength: 512

                  - `url: string`

                    minLength: 1

                - `CitationSearchResultLocationParam object`

                  - `type: "search_result_location"`

                  - `cited_text: string`

                    The full text of the cited block range, concatenated.

                    Always equals the contents of `content[start_block_index:end_block_index]` joined together. The text block is the minimal citable unit; this field is never a substring of a single block. Not counted toward output tokens, and not counted toward input tokens when sent back in subsequent turns.

                  - `end_block_index: number`

                    Exclusive 0-based end index of the cited block range in the source's `content` array.

                    Always greater than `start_block_index`; a single-block citation has `end_block_index = start_block_index + 1`.

                  - `search_result_index: number`

                    0-based index of the cited search result among all `search_result` content blocks in the request, in the order they appear across messages and tool results.

                    Counted separately from `document_index`; server-side web search results are not included in this count.

                    minimum: 0

                  - `source: string`

                  - `start_block_index: number`

                    0-based index of the first cited block in the source's `content` array.

                    minimum: 0

                  - `title: string or null`

            - `ImageBlockParam object`

              - `type: "image"`

              - `source: Base64ImageSource or URLImageSource or FileImageSource`

                - `Base64ImageSource object`

                  - `type: "base64"`

                  - `data: string`

                    format: byte

                  - `media_type: "image/jpeg" or "image/png" or "image/gif" or "image/webp"`

                    - `"image/jpeg"`

                    - `"image/png"`

                    - `"image/gif"`

                    - `"image/webp"`

                - `URLImageSource object`

                  - `type: "url"`

                  - `url: string`

                - `FileImageSource object`

                  - `type: "file"`

                  - `file_id: string`

              - `cache_control: optional CacheControlEphemeral or null`

                Create a cache control breakpoint at this content block.

              - `transformations: optional ImageTransformationsParam or null`

                Configures the transformations the server applies to this image before the model observes it. Each key names a condition the server transforms images for; its value selects the transformation applied. Omitted keys keep their default behavior, and an empty object is equivalent to omitting the field.

                - `oversized_image: optional "downsize" or "error"`

                  What the server does when this image exceeds the model's maximum image size. `"downsize"` (the default) scales the image down to fit, which changes the dimensions the model observes without telling you. `"error"` instead rejects the request with a 400 error naming the image's dimensions and the largest dimensions that fit, so you can scale the image deliberately — your image is never silently scaled down.

                  - `"downsize"`

                  - `"error"`

            - `DocumentBlockParam object`

              - `type: "document"`

              - `source: Base64PDFSource or PlainTextSource or ContentBlockSource or 2 more`

                - `Base64PDFSource object`

                  - `type: "base64"`

                  - `data: string`

                    format: byte

                  - `media_type: "application/pdf"`

                - `PlainTextSource object`

                  - `type: "text"`

                  - `data: string`

                  - `media_type: "text/plain"`

                - `ContentBlockSource object`

                  - `type: "content"`

                  - `content: string or array of ContentBlockSourceContent`

                    - `string`

                    - `ContentBlockSourceContent = array of ContentBlockSourceContent`

                      - `TextBlockParam object`

                      - `ImageBlockParam object`

                - `URLPDFSource object`

                  - `type: "url"`

                  - `url: string`

                - `FileDocumentSource object`

                  - `type: "file"`

                  - `file_id: string`

              - `cache_control: optional CacheControlEphemeral or null`

                Create a cache control breakpoint at this content block.

              - `citations: optional CitationsConfigParam or null`

                - `enabled: optional boolean`

              - `context: optional string or null`

                minLength: 1

              - `title: optional string or null`

                minLength: 1, maxLength: 500

            - `SearchResultBlockParam object`

              - `type: "search_result"`

              - `content: array of TextBlockParam`

                - `type: "text"`

                - `text: string`

                  minLength: 1

                - `cache_control: optional CacheControlEphemeral or null`

                  Create a cache control breakpoint at this content block.

                - `citations: optional array of TextCitationParam or null`

              - `source: string`

              - `title: string`

              - `cache_control: optional CacheControlEphemeral or null`

                Create a cache control breakpoint at this content block.

              - `citations: optional CitationsConfigParam`

            - `ThinkingBlockParam object`

              - `type: "thinking"`

              - `signature: string`

                The `signature` value of this thinking block, exactly as returned by the API in a previous response. Used to verify that the block was generated by Claude.

                Thinking blocks must be passed back unmodified and in their original order; a modified block results in a 400 `invalid_request_error`.

              - `thinking: string`

                The `thinking` text of this block as returned by the API.

            - `RedactedThinkingBlockParam object`

              - `type: "redacted_thinking"`

              - `data: string`

                The `data` value of this redacted thinking block, exactly as returned by the API in a previous response. Opaque and encrypted; pass it back unchanged.

            - `ToolUseBlockParam object`

              - `type: "tool_use"`

              - `id: string`

                pattern: ^[a-zA-Z0-9_-]+$

              - `input: map[unknown]`

              - `name: string`

                minLength: 1, maxLength: 200

              - `cache_control: optional CacheControlEphemeral or null`

                Create a cache control breakpoint at this content block.

              - `caller: optional DirectCaller or ServerToolCaller or ServerToolCaller20260120`

                - `DirectCaller object`

                  Tool invocation directly from the model.

                  - `type: "direct"`

                - `ServerToolCaller object`

                  Tool invocation generated by a server-side tool.

                  - `type: "code_execution_20250825"`

                  - `tool_id: string`

                    pattern: ^srvtoolu_[a-zA-Z0-9_]+$

                - `ServerToolCaller20260120 object`

                  - `type: "code_execution_20260120"`

                  - `tool_id: string`

                    pattern: ^srvtoolu_[a-zA-Z0-9_]+$

              - `toolset_name: optional string or null`

                For a toolset member tool_use, the toolset family this member belongs to.

                minLength: 1, maxLength: 64, pattern: ^[a-zA-Z0-9_-]+$

            - `ToolResultBlockParam object`

              - `type: "tool_result"`

              - `tool_use_id: string`

                pattern: ^[a-zA-Z0-9_-]+$

              - `cache_control: optional CacheControlEphemeral or null`

                Create a cache control breakpoint at this content block.

              - `content: optional string or array of TextBlockParam or ImageBlockParam or SearchResultBlockParam or 3 more`

                - `string`

                - `array of TextBlockParam or ImageBlockParam or SearchResultBlockParam or 3 more`

                  - `TextBlockParam object`

                  - `ImageBlockParam object`

                  - `SearchResultBlockParam object`

                  - `DocumentBlockParam object`

                  - `ToolReferenceBlockParam object`

                    Tool reference block that can be included in tool_result content.

                    - `type: "tool_reference"`

                    - `tool_name: string`

                      minLength: 1, maxLength: 256, pattern: ^[a-zA-Z0-9_-]{1,256}$

                    - `cache_control: optional CacheControlEphemeral or null`

                      Create a cache control breakpoint at this content block.

                  - `BrowserStateBlockParam object`

                    The caller's browser state after a browser toolset member call —
                    the full inventory of open tabs, which tab is active, and any side
                    effects (tabs opened, download state changes) the call produced.

                    At most one per `tool_result`, only on a non-error result answering a
                    browser toolset member `tool_use`. The server renders the
                    model-visible text from it; the model never sees the raw fields.

                    - `type: "browser_state"`

                    - `tabs: array of BrowserStateTabEntry`

                      All tabs open in the browser after this call — the full inventory, not a delta. May be empty. Whenever non-empty, exactly one entry carries `active: true`.

                      maxItems: 100

                      - `tab_id: string`

                        The caller-assigned identifier for this tab, unique within the inventory.

                        minLength: 1, maxLength: 4096, pattern: ^[^\x00-\x1f\x7f-\x9f\u2028\u2029]*$

                      - `title: string`

                        The title of the page the tab is showing. May be empty.

                        maxLength: 4096, pattern: ^[^\x00-\x1f\x7f-\x9f\u2028\u2029]*$

                      - `url: string`

                        The URL of the page the tab is showing. May be empty.

                        maxLength: 4096, pattern: ^[^\x00-\x1f\x7f-\x9f\u2028\u2029]*$

                      - `active: optional boolean`

                        Whether this tab is the active tab after this call. Whenever `tabs` is non-empty, exactly one entry is marked `active: true`.

                    - `cache_control: optional CacheControlEphemeral or null`

                      Create a cache control breakpoint at this content block.

                    - `state_changes: optional array of BrowserStateChange or null`

                      Tabs opened and download state changes during this call. "Nothing to report" is expressed by omitting the field, never by an empty list.

                      minItems: 1, maxItems: 200

                      - `BrowserStateChangeTabOpened object`

                        A tab this call's execution opened that remains open at its end —
                        the creation delta of the `tabs` inventory, not an event log.

                        Carries only the `tab_id`; the tab's `title` and `url` live on its
                        `tabs` entry, which must include the same `tab_id`. A tab opened
                        during a failed call gets no deferred `tab_opened`; it simply appears
                        in the next result's `tabs` inventory.

                        - `type: "tab_opened"`

                        - `tab_id: string`

                          The `tab_id` of the opened tab, present in `tabs`.

                          minLength: 1, maxLength: 4096, pattern: ^[^\x00-\x1f\x7f-\x9f\u2028\u2029]*$

                      - `BrowserStateChangeDownloadStarted object`

                        A file download that started during this call.

                        - `type: "download_started"`

                        - `download_id: string`

                          The caller-assigned identifier for this download, stable across the state changes reporting it.

                          minLength: 1, maxLength: 4096, pattern: ^[^\x00-\x1f\x7f-\x9f\u2028\u2029]*$

                        - `url: string`

                          The final post-redirect URL the download was served from.

                          maxLength: 4096, pattern: ^[^\x00-\x1f\x7f-\x9f\u2028\u2029]*$

                      - `BrowserStateChangeDownloadCompleted object`

                        A file download that finished during this call, reported with the
                        same `download_id` as its `download_started` — or without a prior
                        `download_started`, when the download finished during the call that
                        started it (at most one state change per `download_id` per result).

                        - `type: "download_completed"`

                        - `download_id: string`

                          The caller-assigned identifier for this download, stable across the state changes reporting it.

                          minLength: 1, maxLength: 4096, pattern: ^[^\x00-\x1f\x7f-\x9f\u2028\u2029]*$

                        - `url: string`

                          The final post-redirect URL the download was served from.

                          maxLength: 4096, pattern: ^[^\x00-\x1f\x7f-\x9f\u2028\u2029]*$

                        - `path: optional string or null`

                          Where the executor saved the file, on the executor's filesystem. Only included when another tool in the same environment can read the file at that path.

                          maxLength: 4096, pattern: ^[^\x00-\x1f\x7f-\x9f\u2028\u2029]*$

                        - `size_bytes: optional number or null`

                          The completed download's size.

                          minimum: 0

                      - `BrowserStateChangeDownloadFailed object`

                        A file download that failed — or was cancelled — during this call.

                        - `type: "download_failed"`

                        - `download_id: string`

                          The caller-assigned identifier for this download, stable across the state changes reporting it.

                          minLength: 1, maxLength: 4096, pattern: ^[^\x00-\x1f\x7f-\x9f\u2028\u2029]*$

                        - `url: string`

                          The final post-redirect URL the download was served from.

                          maxLength: 4096, pattern: ^[^\x00-\x1f\x7f-\x9f\u2028\u2029]*$

                        - `error: optional string or null`

                          The failure or cancellation detail, when known.

                          maxLength: 4096, pattern: ^[^\x00-\x1f\x7f-\x9f\u2028\u2029]*$

              - `is_error: optional boolean`

              - `status: optional "running" or "completed" or "failed"`

                The state of the tool call after this result. `running` keeps the call open, so that later `user` messages can send more results for it. `running` works only for a call to a custom tool that the request defines, and only when the model made that call directly, not from code execution. The request must then declare the `wait_20261101` tool. `completed` and `failed` end the call, and `failed` means the same as `is_error: true`. `status` and `is_error` cannot be sent together. Without `status`, the call ends as `failed` if `is_error` is true, and as `completed` otherwise.

                - `"running"`

                - `"completed"`

                - `"failed"`

              - `toolset_name: optional string or null`

                For a toolset member tool_result, the toolset family of the paired tool_use.

                minLength: 1, maxLength: 64, pattern: ^[a-zA-Z0-9_-]+$

            - `ServerToolUseBlockParam object`

              - `type: "server_tool_use"`

              - `id: string`

                pattern: ^srvtoolu_[a-zA-Z0-9_]+$

              - `input: map[unknown]`

              - `name: "web_search" or "web_fetch" or "code_execution" or 4 more`

                - `"web_search"`

                - `"web_fetch"`

                - `"code_execution"`

                - `"bash_code_execution"`

                - `"text_editor_code_execution"`

                - `"tool_search_tool_regex"`

                - `"tool_search_tool_bm25"`

              - `cache_control: optional CacheControlEphemeral or null`

                Create a cache control breakpoint at this content block.

              - `caller: optional DirectCaller or ServerToolCaller or ServerToolCaller20260120`

                - `DirectCaller object`

                  Tool invocation directly from the model.

                - `ServerToolCaller object`

                  Tool invocation generated by a server-side tool.

                - `ServerToolCaller20260120 object`

            - `WebSearchToolResultBlockParam object`

              - `type: "web_search_tool_result"`

              - `content: WebSearchToolResultBlockParamContent`

                - `WebSearchToolResultBlockItem = array of WebSearchResultBlockParam`

                  - `type: "web_search_result"`

                  - `encrypted_content: string`

                  - `title: string`

                  - `url: string`

                  - `page_age: optional string or null`

                - `WebSearchToolRequestErrorObject object`

                  - `type: "web_search_tool_result_error"`

                  - `error_code: WebSearchToolResultErrorCode`

                    - `"invalid_tool_input"`

                    - `"unavailable"`

                    - `"max_uses_exceeded"`

                    - `"too_many_requests"`

                    - `"query_too_long"`

                    - `"request_too_large"`

              - `tool_use_id: string`

                pattern: ^srvtoolu_[a-zA-Z0-9_]+$

              - `cache_control: optional CacheControlEphemeral or null`

                Create a cache control breakpoint at this content block.

              - `caller: optional DirectCaller or ServerToolCaller or ServerToolCaller20260120`

                - `DirectCaller object`

                  Tool invocation directly from the model.

                - `ServerToolCaller object`

                  Tool invocation generated by a server-side tool.

                - `ServerToolCaller20260120 object`

            - `WebFetchToolResultBlockParam object`

              - `type: "web_fetch_tool_result"`

              - `content: WebFetchToolResultErrorBlockParam or WebFetchBlockParam`

                - `WebFetchToolResultErrorBlockParam object`

                  - `type: "web_fetch_tool_result_error"`

                  - `error_code: WebFetchToolResultErrorCode`

                    - `"invalid_tool_input"`

                    - `"url_too_long"`

                    - `"url_not_allowed"`

                    - `"url_not_in_prior_context"`

                    - `"url_not_accessible"`

                    - `"unsupported_content_type"`

                    - `"too_many_requests"`

                    - `"max_uses_exceeded"`

                    - `"unavailable"`

                    - `"content_too_large"`

                - `WebFetchBlockParam object`

                  - `type: "web_fetch_result"`

                  - `content: DocumentBlockParam`

                  - `url: string`

                    Fetched content URL

                  - `retrieved_at: optional string or null`

                    ISO 8601 timestamp when the content was retrieved

              - `tool_use_id: string`

                pattern: ^srvtoolu_[a-zA-Z0-9_]+$

              - `cache_control: optional CacheControlEphemeral or null`

                Create a cache control breakpoint at this content block.

              - `caller: optional DirectCaller or ServerToolCaller or ServerToolCaller20260120`

                - `DirectCaller object`

                  Tool invocation directly from the model.

                - `ServerToolCaller object`

                  Tool invocation generated by a server-side tool.

                - `ServerToolCaller20260120 object`

            - `CodeExecutionToolResultBlockParam object`

              - `type: "code_execution_tool_result"`

              - `content: CodeExecutionToolResultBlockParamContent`

                - `CodeExecutionToolResultErrorParam object`

                  - `type: "code_execution_tool_result_error"`

                  - `error_code: CodeExecutionToolResultErrorCode`

                    - `"invalid_tool_input"`

                    - `"unavailable"`

                    - `"too_many_requests"`

                    - `"execution_time_exceeded"`

                - `CodeExecutionResultBlockParam object`

                  - `type: "code_execution_result"`

                  - `content: array of CodeExecutionOutputBlockParam`

                    - `type: "code_execution_output"`

                    - `file_id: string`

                  - `return_code: number`

                  - `stderr: string`

                  - `stdout: string`

                - `EncryptedCodeExecutionResultBlockParam object`

                  The output and exit code of Python code that Claude ran with the code execution tool, with standard output in encrypted form, sent back in a later request.

                  - `type: "encrypted_code_execution_result"`

                  - `content: array of CodeExecutionOutputBlockParam`

                    - `type: "code_execution_output"`

                    - `file_id: string`

                  - `encrypted_stdout: string`

                  - `return_code: number`

                  - `stderr: string`

              - `tool_use_id: string`

                pattern: ^srvtoolu_[a-zA-Z0-9_]+$

              - `cache_control: optional CacheControlEphemeral or null`

                Create a cache control breakpoint at this content block.

            - `BashCodeExecutionToolResultBlockParam object`

              - `type: "bash_code_execution_tool_result"`

              - `content: BashCodeExecutionToolResultErrorParam or BashCodeExecutionResultBlockParam`

                - `BashCodeExecutionToolResultErrorParam object`

                  - `type: "bash_code_execution_tool_result_error"`

                  - `error_code: BashCodeExecutionToolResultErrorCode`

                    - `"invalid_tool_input"`

                    - `"unavailable"`

                    - `"too_many_requests"`

                    - `"execution_time_exceeded"`

                    - `"output_file_too_large"`

                - `BashCodeExecutionResultBlockParam object`

                  - `type: "bash_code_execution_result"`

                  - `content: array of BashCodeExecutionOutputBlockParam`

                    - `type: "bash_code_execution_output"`

                    - `file_id: string`

                  - `return_code: number`

                  - `stderr: string`

                  - `stdout: string`

              - `tool_use_id: string`

                pattern: ^srvtoolu_[a-zA-Z0-9_]+$

              - `cache_control: optional CacheControlEphemeral or null`

                Create a cache control breakpoint at this content block.

            - `TextEditorCodeExecutionToolResultBlockParam object`

              - `type: "text_editor_code_execution_tool_result"`

              - `content: TextEditorCodeExecutionToolResultErrorParam or TextEditorCodeExecutionViewResultBlockParam or TextEditorCodeExecutionCreateResultBlockParam or TextEditorCodeExecutionStrReplaceResultBlockParam`

                - `TextEditorCodeExecutionToolResultErrorParam object`

                  - `type: "text_editor_code_execution_tool_result_error"`

                  - `error_code: TextEditorCodeExecutionToolResultErrorCode`

                    - `"invalid_tool_input"`

                    - `"unavailable"`

                    - `"too_many_requests"`

                    - `"execution_time_exceeded"`

                    - `"file_not_found"`

                  - `error_message: optional string or null`

                - `TextEditorCodeExecutionViewResultBlockParam object`

                  - `type: "text_editor_code_execution_view_result"`

                  - `content: string`

                  - `file_type: "text" or "image" or "pdf"`

                    - `"text"`

                    - `"image"`

                    - `"pdf"`

                  - `num_lines: optional number or null`

                  - `start_line: optional number or null`

                  - `total_lines: optional number or null`

                - `TextEditorCodeExecutionCreateResultBlockParam object`

                  - `type: "text_editor_code_execution_create_result"`

                  - `is_file_update: boolean`

                - `TextEditorCodeExecutionStrReplaceResultBlockParam object`

                  - `type: "text_editor_code_execution_str_replace_result"`

                  - `lines: optional array of string or null`

                  - `new_lines: optional number or null`

                  - `new_start: optional number or null`

                  - `old_lines: optional number or null`

                  - `old_start: optional number or null`

              - `tool_use_id: string`

                pattern: ^srvtoolu_[a-zA-Z0-9_]+$

              - `cache_control: optional CacheControlEphemeral or null`

                Create a cache control breakpoint at this content block.

            - `ToolSearchToolResultBlockParam object`

              - `type: "tool_search_tool_result"`

              - `content: ToolSearchToolResultErrorParam or ToolSearchToolSearchResultBlockParam`

                - `ToolSearchToolResultErrorParam object`

                  - `type: "tool_search_tool_result_error"`

                  - `error_code: ToolSearchToolResultErrorCode`

                    - `"invalid_tool_input"`

                    - `"unavailable"`

                    - `"too_many_requests"`

                    - `"execution_time_exceeded"`

                  - `error_message: optional string or null`

                - `ToolSearchToolSearchResultBlockParam object`

                  - `type: "tool_search_tool_search_result"`

                  - `tool_references: array of ToolReferenceBlockParam`

                    - `type: "tool_reference"`

                    - `tool_name: string`

                      minLength: 1, maxLength: 256, pattern: ^[a-zA-Z0-9_-]{1,256}$

                    - `cache_control: optional CacheControlEphemeral or null`

                      Create a cache control breakpoint at this content block.

              - `tool_use_id: string`

                pattern: ^srvtoolu_[a-zA-Z0-9_]+$

              - `cache_control: optional CacheControlEphemeral or null`

                Create a cache control breakpoint at this content block.

            - `ContainerUploadBlockParam object`

              A content block that represents a file to be uploaded to the container
              Files uploaded via this block will be available in the container's input directory.

              - `type: "container_upload"`

              - `file_id: string`

              - `cache_control: optional CacheControlEphemeral or null`

                Create a cache control breakpoint at this content block.

        - `role: "user"`

      - `AssistantMessageParam object`

        - `content: MessageContentParam`

        - `role: "assistant"`

      - `SystemMessageParam object`

        - `content: string or array of TextBlockParam`

          - `string`

          - `Blocks = array of TextBlockParam`

            - `type: "text"`

            - `text: string`

              minLength: 1

            - `cache_control: optional CacheControlEphemeral or null`

              Create a cache control breakpoint at this content block.

            - `citations: optional array of TextCitationParam or null`

        - `role: "system"`

    - `model: Model`

      The model that will complete your prompt.

      See [models](https://docs.anthropic.com/en/docs/models-overview) for additional details and options.

      - `"claude-opus-5-6"`

        Powerful intelligence for coding, knowledge work, and long-running agents

      - `"claude-sonnet-5-6"`

        Efficient model for coding and agents

      - `"claude-fable-5-2"`

        Built for the most ambitious work in coding, enterprise workflows, and the sciences

      - `"claude-mythos-5-2"`

        Built for the most demanding cybersecurity and life sciences research, available through verification programs

      - `"claude-haiku-5-5"`

        Fastest model for high-volume, real-time tasks

      - `"claude-sonnet-5-5"`

        Efficient model for coding and agents

      - `"claude-fable-5-1"`

        Frontier intelligence for ambitious tasks across coding, scientific discovery, and enterprise workflows

      - `"claude-opus-5-5"`

        Powerful intelligence for coding, knowledge work, and long-running agents

      - `"claude-mythos-5-1"`

        Our most capable model for cybersecurity and biology research, available through trusted access programs

      - `"claude-sonnet-5"`

        Efficient model for coding and agents

      - `"claude-fable-5"`

        Next generation of intelligence for the hardest knowledge work and coding problems

      - `"claude-mythos-5"`

        Most capable model for cybersecurity and biology research

      - `"claude-opus-5"`

        Powerful intelligence for long-running agents and coding

      - `"claude-opus-4-8"`

        Powerful intelligence for long-running agents and coding

      - `"claude-opus-4-7"`

        Powerful intelligence for long-running agents and coding

      - `"claude-opus-4-6"`

        Powerful intelligence for long-running agents and coding

      - `"claude-sonnet-4-6"`

        Best combination of speed and intelligence

      - `"claude-haiku-4-5"`

      - `"claude-haiku-4-5-20251001"`

      - `"claude-opus-4-5"`

        **Deprecated**: Will reach end-of-life on January 22, 2027. Please migrate to claude-opus-5-5. Visit https://docs.anthropic.com/en/docs/resources/model-deprecations for more information.

        Powerful intelligence for long-running agents and coding

      - `"claude-opus-4-5-20251101"`

        **Deprecated**: Will reach end-of-life on January 22, 2027. Please migrate to claude-opus-5-5. Visit https://docs.anthropic.com/en/docs/resources/model-deprecations for more information.

        Powerful intelligence for long-running agents and coding

      - `string`

    - `cache_control: optional CacheControlEphemeral or null`

      Top-level cache control automatically applies a cache_control marker to the last cacheable block in the request.

    - `container: optional MessageCreateParamsContainer or null`

      Container identifier for reuse across requests.

      - `ContainerParams object`

        Container parameters with skills to be loaded.

        - `id: optional string or null`

          Container id

        - `skills: optional array of SkillParams or null`

          List of skills to load in the container

          maxItems: 20

          - `type: "anthropic" or "custom"`

            Type of skill - either 'anthropic' (built-in) or 'custom' (user-defined)

            - `"anthropic"`

            - `"custom"`

          - `skill_id: string`

            Skill ID

            minLength: 1, maxLength: 64

          - `version: optional string`

            Skill version or 'latest' for most recent version

            minLength: 1, maxLength: 64

      - `string`

    - `diagnostics: optional DiagnosticsParam or null`

      Request-level diagnostics. Supply `previous_message_id` to have the response include `diagnostics.cache_miss_reason` explaining any prompt-cache divergence from that prior request.

      - `previous_message_id: optional string or null`

        The `id` (`msg_...`) from this client's previous /v1/messages response. The server compares that request's prompt fingerprint against this one and returns `diagnostics.cache_miss_reason` when the prompt-cache prefix could not be reused. Pass `null` on the first turn to opt in without a prior message to compare.

        maxLength: 256

    - `inference_geo: optional string or null`

      Specifies the geographic region for inference processing. If not specified, the workspace's `default_inference_geo` is used.

    - `metadata: optional Metadata`

      An object describing metadata about the request.

      - `user_id: optional string or null`

        An external identifier for the user who is associated with the request.

        This should be a uuid, hash value, or other opaque identifier. Anthropic may use this id to help detect abuse. Do not include any identifying information such as name, email address, or phone number.

        maxLength: 512

    - `output_config: optional OutputConfig`

      Configuration options for the model's output, such as the output format.

      - `effort: optional "low" or "medium" or "high" or 2 more or null`

        How much effort the model should put into its response. Higher effort levels may result in more thorough analysis but take longer.

        Valid values are `low`, `medium`, `high`, `xhigh`, or `max`.

        - `"low"`

        - `"medium"`

        - `"high"`

        - `"xhigh"`

        - `"max"`

      - `format: optional JSONOutputFormat or null`

        A schema to specify Claude's output format in responses. See [structured outputs](https://platform.claude.com/docs/en/build-with-claude/structured-outputs?sdk=http)

        - `type: "json_schema"`

        - `schema: map[unknown]`

          The JSON schema of the format

    - `service_tier: optional "auto" or "standard_only"`

      Determines whether to use priority capacity (if available) or standard capacity for this request.

      Anthropic offers different levels of service for your API requests. See [service-tiers](https://platform.claude.com/docs/en/api/service-tiers?sdk=http) for details.

      - `"auto"`

      - `"standard_only"`

    - `speed: optional "standard" or "fast" or null`

      The inference speed mode for this request. `"fast"` enables high output-tokens-per-second inference.

      Some models require the `fast-mode-2026-02-01` beta header when `speed` is `"fast"`. See [fast mode](https://platform.claude.com/docs/en/build-with-claude/fast-mode?sdk=http) for which models.

      - `"standard"`

      - `"fast"`

    - `stop_sequences: optional array of string`

      Custom text sequences that will cause the model to stop generating.

      Our models will normally stop when they have naturally completed their turn, which will result in a response `stop_reason` of `"end_turn"`.

      If you want the model to stop generating when it encounters custom strings of text, you can use the `stop_sequences` parameter. If the model encounters one of the custom sequences, the response `stop_reason` value will be `"stop_sequence"` and the response `stop_sequence` value will contain the matched stop sequence.

    - `stream: optional boolean`

      Whether to incrementally stream the response using server-sent events. When `true`, SDKs return a raw event stream.

      In the TypeScript, Python and Ruby SDKs, the recommended way to stream is `messages.stream()`. It sets `stream` for you and accumulates the events into the final message. See [Streaming with SDKs](https://platform.claude.com/docs/en/build-with-claude/streaming?sdk=http#streaming-with-sdks) for an example in each language.

    - `system: optional string or array of TextBlockParam`

      System prompt.

      A system prompt is a way of providing context and instructions to Claude, such as specifying a particular goal or role. See our [guide to system prompts](https://platform.claude.com/docs/en/build-with-claude/prompt-engineering/claude-prompting-best-practices?sdk=http#give-claude-a-role).

      - `string`

      - `array of TextBlockParam`

        - `type: "text"`

        - `text: string`

          minLength: 1

        - `cache_control: optional CacheControlEphemeral or null`

          Create a cache control breakpoint at this content block.

        - `citations: optional array of TextCitationParam or null`

    - `thinking: optional ThinkingConfigParam`

      Configuration for Claude's thinking.

      With `{"type": "adaptive"}`, Claude decides when and how much to think. With `{"type": "enabled"}` (manual extended thinking), you set a `budget_tokens` of at least 1,024. Thinking tokens count toward your `max_tokens` limit.

      Which `type` values are accepted, and what happens when you omit `thinking`, depend on the model. See [thinking](https://platform.claude.com/docs/en/build-with-claude/thinking?sdk=http#configuring-thinking) for each model's behavior.

      - `ThinkingConfigEnabled object`

        - `type: "enabled"`

        - `budget_tokens: number`

          Determines how many tokens Claude can use for its internal reasoning process. Larger budgets can enable more thorough analysis for complex problems, improving response quality.

          Must be ≥1024 and less than `max_tokens`.

          See [extended thinking](https://platform.claude.com/docs/en/build-with-claude/extended-thinking?sdk=http) for details.

          minimum: 1024

        - `display: optional "summarized" or "omitted" or null`

          Controls how thinking content appears in the response. When set to `summarized`, thinking is returned normally. When set to `omitted`, thinking content is redacted but a signature is returned for multi-turn continuity. The default depends on the model; see [Controlling thinking display](https://platform.claude.com/docs/en/build-with-claude/thinking?sdk=http#controlling-thinking-display).

          - `"summarized"`

          - `"omitted"`

      - `ThinkingConfigDisabled object`

        - `type: "disabled"`

      - `ThinkingConfigBetweenTools object`

        - `type: "between_tools"`

      - `ThinkingConfigAdaptive object`

        - `type: "adaptive"`

        - `display: optional "summarized" or "omitted" or null`

          Controls how thinking content appears in the response. When set to `summarized`, thinking is returned normally. When set to `omitted`, thinking content is redacted but a signature is returned for multi-turn continuity. The default depends on the model; see [Controlling thinking display](https://platform.claude.com/docs/en/build-with-claude/thinking?sdk=http#controlling-thinking-display).

          - `"summarized"`

          - `"omitted"`

    - `tool_choice: optional ToolChoice`

      How the model should use the provided tools. The model can use a specific tool, any available tool, decide by itself, or not use tools at all.

      - `ToolChoiceAuto object`

        The model will automatically decide whether to use tools.

        - `type: "auto"`

        - `disable_parallel_tool_use: optional boolean`

          Whether to disable parallel tool use.

          Defaults to `false`. If set to `true`, the model will output at most one tool use.

      - `ToolChoiceAny object`

        The model will use any available tools.

        - `type: "any"`

        - `disable_parallel_tool_use: optional boolean`

          Whether to disable parallel tool use.

          Defaults to `false`. If set to `true`, the model will output exactly one tool use.

      - `ToolChoiceTool object`

        The model will use the specified tool with `tool_choice.name`.

        - `type: "tool"`

        - `name: string`

          The name of the tool to use.

        - `disable_parallel_tool_use: optional boolean`

          Whether to disable parallel tool use.

          Defaults to `false`. If set to `true`, the model will output exactly one tool use.

      - `ToolChoiceNone object`

        The model will not be allowed to use tools.

        - `type: "none"`

    - `tools: optional array of ToolUnion`

      Definitions of tools that the model may use.

      If you include `tools` in your API request, the model may return `tool_use` content blocks that represent the model's use of those tools. You can then run those tools using the tool input generated by the model and then optionally return results back to the model using `tool_result` content blocks.

      There are two types of tools: **client tools** and **server tools**. The behavior described below applies to client tools. For [server tools](https://platform.claude.com/docs/en/agents-and-tools/tool-use/server-tools?sdk=http), see their individual documentation as each has its own behavior (e.g., the [web search tool](https://platform.claude.com/docs/en/agents-and-tools/tool-use/web-search-tool?sdk=http)).

      Each tool definition includes:

      * `name`: Name of the tool.
      * `description`: Optional, but strongly-recommended description of the tool.
      * `input_schema`: [JSON schema](https://json-schema.org/draft/2020-12) for the tool `input` shape that the model will produce in `tool_use` output content blocks.

      For example, if you defined `tools` as:

      ```json
      [
        {
          "name": "get_stock_price",
          "description": "Get the current stock price for a given ticker symbol.",
          "input_schema": {
            "type": "object",
            "properties": {
              "ticker": {
                "type": "string",
                "description": "The stock ticker symbol, e.g. AAPL for Apple Inc."
              }
            },
            "required": ["ticker"]
          }
        }
      ]
      ```

      And then asked the model "What's the S&P 500 at today?", the model might produce `tool_use` content blocks in the response like this:

      ```json
      [
        {
          "type": "tool_use",
          "id": "toolu_01D7FLrfh4GYq7yT1ULFeyMV",
          "name": "get_stock_price",
          "input": { "ticker": "^GSPC" }
        }
      ]
      ```

      You might then run your `get_stock_price` tool with `{"ticker": "^GSPC"}` as an input, and return the following back to the model in a subsequent `user` message:

      ```json
      [
        {
          "type": "tool_result",
          "tool_use_id": "toolu_01D7FLrfh4GYq7yT1ULFeyMV",
          "content": "259.75 USD"
        }
      ]
      ```

      Tools can be used for workflows that include running client-side tools and functions, or more generally whenever you want the model to produce a particular JSON structure of output.

      See our [guide](https://platform.claude.com/docs/en/agents-and-tools/tool-use/overview?sdk=http) for more details.

      - `Tool object`

        - `type: optional "custom" or null`

        - `input_schema: object`

          [JSON schema](https://json-schema.org/draft/2020-12) for this tool's input.

          This defines the shape of the `input` that your tool accepts and that the model will produce.

          - `type: "object"`

          - `properties: optional map[unknown] or null`

          - `required: optional array of string or null`

        - `name: string`

          Name of the tool.

          This is how the tool will be called by the model and in `tool_use` blocks.

          minLength: 1, maxLength: 128, pattern: ^[a-zA-Z0-9_-]{1,128}$

        - `allowed_callers: optional array of "direct" or "code_execution_20250825" or "code_execution_20260120" or "code_execution_20260521"`

          - `"direct"`

          - `"code_execution_20250825"`

          - `"code_execution_20260120"`

          - `"code_execution_20260521"`

        - `cache_control: optional CacheControlEphemeral or null`

          Create a cache control breakpoint at this content block.

        - `defer_loading: optional boolean`

          If true, tool will not be included in initial system prompt. Only loaded when returned via tool_reference from tool search.

        - `description: optional string`

          Description of what this tool does.

          Tool descriptions should be as detailed as possible. The more information that the model has about what the tool is and how to use it, the better it will perform. You can use natural language descriptions to reinforce important aspects of the tool input JSON schema.

        - `eager_input_streaming: optional boolean or null`

          Enable eager input streaming for this tool. When true, tool input parameters will be streamed incrementally as they are generated, and types will be inferred on-the-fly rather than buffering the full JSON output. When false, streaming is disabled for this tool even if the fine-grained-tool-streaming beta is active. When null (default), uses the default behavior based on beta headers.

        - `input_examples: optional array of map[unknown]`

        - `strict: optional boolean`

          When true, guarantees schema validation on tool names and inputs

      - `ToolBash20250124 object`

        - `type: "bash_20250124"`

        - `name: "bash"`

          Name of the tool.

          This is how the tool will be called by the model and in `tool_use` blocks.

        - `allowed_callers: optional array of "direct" or "code_execution_20250825" or "code_execution_20260120" or "code_execution_20260521"`

          - `"direct"`

          - `"code_execution_20250825"`

          - `"code_execution_20260120"`

          - `"code_execution_20260521"`

        - `cache_control: optional CacheControlEphemeral or null`

          Create a cache control breakpoint at this content block.

        - `defer_loading: optional boolean`

          If true, tool will not be included in initial system prompt. Only loaded when returned via tool_reference from tool search.

        - `input_examples: optional array of map[unknown]`

        - `strict: optional boolean`

          When true, guarantees schema validation on tool names and inputs

      - `CodeExecutionTool20250522 object`

        - `type: "code_execution_20250522"`

        - `name: "code_execution"`

          Name of the tool.

          This is how the tool will be called by the model and in `tool_use` blocks.

        - `allowed_callers: optional array of "direct" or "code_execution_20250825" or "code_execution_20260120" or "code_execution_20260521"`

          - `"direct"`

          - `"code_execution_20250825"`

          - `"code_execution_20260120"`

          - `"code_execution_20260521"`

        - `cache_control: optional CacheControlEphemeral or null`

          Create a cache control breakpoint at this content block.

        - `defer_loading: optional boolean`

          If true, tool will not be included in initial system prompt. Only loaded when returned via tool_reference from tool search.

        - `strict: optional boolean`

          When true, guarantees schema validation on tool names and inputs

      - `CodeExecutionTool20250825 object`

        - `type: "code_execution_20250825"`

        - `name: "code_execution"`

          Name of the tool.

          This is how the tool will be called by the model and in `tool_use` blocks.

        - `allowed_callers: optional array of "direct" or "code_execution_20250825" or "code_execution_20260120" or "code_execution_20260521"`

          - `"direct"`

          - `"code_execution_20250825"`

          - `"code_execution_20260120"`

          - `"code_execution_20260521"`

        - `cache_control: optional CacheControlEphemeral or null`

          Create a cache control breakpoint at this content block.

        - `defer_loading: optional boolean`

          If true, tool will not be included in initial system prompt. Only loaded when returned via tool_reference from tool search.

        - `strict: optional boolean`

          When true, guarantees schema validation on tool names and inputs

      - `CodeExecutionTool20260120 object`

        A `tools` entry for the code execution tool, version `code_execution_20260120`. It adds REPL state persistence to version `code_execution_20250825`.

        REPL state persistence applies with programmatic tool calling. With it, the Python interpreter state, such as variable bindings, persists across requests that reuse the container.

        See the [code execution tool guide](https://platform.claude.com/docs/en/agents-and-tools/tool-use/code-execution-tool?sdk=http#tool-versions) to learn what each tool version adds.

        - `type: "code_execution_20260120"`

        - `name: "code_execution"`

          Name of the tool.

          This is how the tool will be called by the model and in `tool_use` blocks.

        - `allowed_callers: optional array of "direct" or "code_execution_20250825" or "code_execution_20260120" or "code_execution_20260521"`

          - `"direct"`

          - `"code_execution_20250825"`

          - `"code_execution_20260120"`

          - `"code_execution_20260521"`

        - `cache_control: optional CacheControlEphemeral or null`

          Create a cache control breakpoint at this content block.

        - `defer_loading: optional boolean`

          If true, tool will not be included in initial system prompt. Only loaded when returned via tool_reference from tool search.

        - `strict: optional boolean`

          When true, guarantees schema validation on tool names and inputs

      - `CodeExecutionTool20260521 object`

        Code execution tool with REPL state persistence.

        - `type: "code_execution_20260521"`

        - `name: "code_execution"`

          Name of the tool.

          This is how the tool will be called by the model and in `tool_use` blocks.

        - `allowed_callers: optional array of "direct" or "code_execution_20250825" or "code_execution_20260120" or "code_execution_20260521"`

          - `"direct"`

          - `"code_execution_20250825"`

          - `"code_execution_20260120"`

          - `"code_execution_20260521"`

        - `cache_control: optional CacheControlEphemeral or null`

          Create a cache control breakpoint at this content block.

        - `defer_loading: optional boolean`

          If true, tool will not be included in initial system prompt. Only loaded when returned via tool_reference from tool search.

        - `strict: optional boolean`

          When true, guarantees schema validation on tool names and inputs

      - `BrowserToolset20260801 object`

        The browser toolset: a single `tools[]` entry (carrying no
        `name`) that declares the browser tool family. The model is served
        the family's tool with any members disabled via `configs` removed
        from its schema.

        - `type: "browser_toolset_20260801"`

        - `cache_control: optional CacheControlEphemeral or null`

          Create a cache control breakpoint at this content block.

        - `configs: optional BrowserToolsetConfigs or null`

          Sparse per-member overrides, keyed by member name. Absent, null, and {} are equivalent; a member's defaults apply wherever its key is absent.

          - `type: optional BrowserTypeConfig or null`

            `type`'s config overrides.

            - `defer_loading: optional boolean or null`

              Defer loading for this member. Must resolve to the same value on every enabled member of the toolset.

            - `enabled: optional boolean or null`

              Whether this member is offered to the model. Default is per member, per the toolset's documentation. A member whose enabled resolves false is withheld from the served schema.

          - `close_tab: optional BrowserCloseTabConfig or null`

            `close_tab`'s config overrides.

            - `defer_loading: optional boolean or null`

              Defer loading for this member. Must resolve to the same value on every enabled member of the toolset.

            - `enabled: optional boolean or null`

              Whether this member is offered to the model. Default is per member, per the toolset's documentation. A member whose enabled resolves false is withheld from the served schema.

          - `double_click: optional BrowserDoubleClickConfig or null`

            `double_click`'s config overrides.

            - `defer_loading: optional boolean or null`

              Defer loading for this member. Must resolve to the same value on every enabled member of the toolset.

            - `enabled: optional boolean or null`

              Whether this member is offered to the model. Default is per member, per the toolset's documentation. A member whose enabled resolves false is withheld from the served schema.

          - `file_upload: optional BrowserFileUploadConfig or null`

            `file_upload`'s config overrides.

            - `defer_loading: optional boolean or null`

              Defer loading for this member. Must resolve to the same value on every enabled member of the toolset.

            - `enabled: optional boolean or null`

              Whether this member is offered to the model. Default is per member, per the toolset's documentation. A member whose enabled resolves false is withheld from the served schema.

          - `find: optional BrowserFindConfig or null`

            `find`'s config overrides.

            - `defer_loading: optional boolean or null`

              Defer loading for this member. Must resolve to the same value on every enabled member of the toolset.

            - `enabled: optional boolean or null`

              Whether this member is offered to the model. Default is per member, per the toolset's documentation. A member whose enabled resolves false is withheld from the served schema.

          - `form_input: optional BrowserFormInputConfig or null`

            `form_input`'s config overrides.

            - `defer_loading: optional boolean or null`

              Defer loading for this member. Must resolve to the same value on every enabled member of the toolset.

            - `enabled: optional boolean or null`

              Whether this member is offered to the model. Default is per member, per the toolset's documentation. A member whose enabled resolves false is withheld from the served schema.

          - `get_page_text: optional BrowserGetPageTextConfig or null`

            `get_page_text`'s config overrides.

            - `defer_loading: optional boolean or null`

              Defer loading for this member. Must resolve to the same value on every enabled member of the toolset.

            - `enabled: optional boolean or null`

              Whether this member is offered to the model. Default is per member, per the toolset's documentation. A member whose enabled resolves false is withheld from the served schema.

          - `hold_key: optional BrowserHoldKeyConfig or null`

            `hold_key`'s config overrides.

            - `defer_loading: optional boolean or null`

              Defer loading for this member. Must resolve to the same value on every enabled member of the toolset.

            - `enabled: optional boolean or null`

              Whether this member is offered to the model. Default is per member, per the toolset's documentation. A member whose enabled resolves false is withheld from the served schema.

          - `hover: optional BrowserHoverConfig or null`

            `hover`'s config overrides.

            - `defer_loading: optional boolean or null`

              Defer loading for this member. Must resolve to the same value on every enabled member of the toolset.

            - `enabled: optional boolean or null`

              Whether this member is offered to the model. Default is per member, per the toolset's documentation. A member whose enabled resolves false is withheld from the served schema.

          - `javascript_exec: optional BrowserJavaScriptExecConfig or null`

            `javascript_exec`'s config overrides.

            - `defer_loading: optional boolean or null`

              Defer loading for this member. Must resolve to the same value on every enabled member of the toolset.

            - `enabled: optional boolean or null`

              Whether this member is offered to the model. Default is per member, per the toolset's documentation. A member whose enabled resolves false is withheld from the served schema.

          - `key: optional BrowserKeyConfig or null`

            `key`'s config overrides.

            - `defer_loading: optional boolean or null`

              Defer loading for this member. Must resolve to the same value on every enabled member of the toolset.

            - `enabled: optional boolean or null`

              Whether this member is offered to the model. Default is per member, per the toolset's documentation. A member whose enabled resolves false is withheld from the served schema.

          - `left_click: optional BrowserLeftClickConfig or null`

            `left_click`'s config overrides.

            - `defer_loading: optional boolean or null`

              Defer loading for this member. Must resolve to the same value on every enabled member of the toolset.

            - `enabled: optional boolean or null`

              Whether this member is offered to the model. Default is per member, per the toolset's documentation. A member whose enabled resolves false is withheld from the served schema.

          - `left_click_drag: optional BrowserLeftClickDragConfig or null`

            `left_click_drag`'s config overrides.

            - `defer_loading: optional boolean or null`

              Defer loading for this member. Must resolve to the same value on every enabled member of the toolset.

            - `enabled: optional boolean or null`

              Whether this member is offered to the model. Default is per member, per the toolset's documentation. A member whose enabled resolves false is withheld from the served schema.

          - `left_mouse_down: optional BrowserLeftMouseDownConfig or null`

            `left_mouse_down`'s config overrides.

            - `defer_loading: optional boolean or null`

              Defer loading for this member. Must resolve to the same value on every enabled member of the toolset.

            - `enabled: optional boolean or null`

              Whether this member is offered to the model. Default is per member, per the toolset's documentation. A member whose enabled resolves false is withheld from the served schema.

          - `left_mouse_up: optional BrowserLeftMouseUpConfig or null`

            `left_mouse_up`'s config overrides.

            - `defer_loading: optional boolean or null`

              Defer loading for this member. Must resolve to the same value on every enabled member of the toolset.

            - `enabled: optional boolean or null`

              Whether this member is offered to the model. Default is per member, per the toolset's documentation. A member whose enabled resolves false is withheld from the served schema.

          - `list_tabs: optional BrowserListTabsConfig or null`

            `list_tabs`'s config overrides.

            - `defer_loading: optional boolean or null`

              Defer loading for this member. Must resolve to the same value on every enabled member of the toolset.

            - `enabled: optional boolean or null`

              Whether this member is offered to the model. Default is per member, per the toolset's documentation. A member whose enabled resolves false is withheld from the served schema.

          - `middle_click: optional BrowserMiddleClickConfig or null`

            `middle_click`'s config overrides.

            - `defer_loading: optional boolean or null`

              Defer loading for this member. Must resolve to the same value on every enabled member of the toolset.

            - `enabled: optional boolean or null`

              Whether this member is offered to the model. Default is per member, per the toolset's documentation. A member whose enabled resolves false is withheld from the served schema.

          - `mouse_move: optional BrowserMouseMoveConfig or null`

            `mouse_move`'s config overrides.

            - `defer_loading: optional boolean or null`

              Defer loading for this member. Must resolve to the same value on every enabled member of the toolset.

            - `enabled: optional boolean or null`

              Whether this member is offered to the model. Default is per member, per the toolset's documentation. A member whose enabled resolves false is withheld from the served schema.

          - `navigate: optional BrowserNavigateConfig or null`

            `navigate`'s config overrides.

            - `defer_loading: optional boolean or null`

              Defer loading for this member. Must resolve to the same value on every enabled member of the toolset.

            - `enabled: optional boolean or null`

              Whether this member is offered to the model. Default is per member, per the toolset's documentation. A member whose enabled resolves false is withheld from the served schema.

          - `new_tab: optional BrowserNewTabConfig or null`

            `new_tab`'s config overrides.

            - `defer_loading: optional boolean or null`

              Defer loading for this member. Must resolve to the same value on every enabled member of the toolset.

            - `enabled: optional boolean or null`

              Whether this member is offered to the model. Default is per member, per the toolset's documentation. A member whose enabled resolves false is withheld from the served schema.

          - `read_console: optional BrowserReadConsoleConfig or null`

            `read_console`'s config overrides.

            - `defer_loading: optional boolean or null`

              Defer loading for this member. Must resolve to the same value on every enabled member of the toolset.

            - `enabled: optional boolean or null`

              Whether this member is offered to the model. Default is per member, per the toolset's documentation. A member whose enabled resolves false is withheld from the served schema.

          - `read_network: optional BrowserReadNetworkConfig or null`

            `read_network`'s config overrides.

            - `defer_loading: optional boolean or null`

              Defer loading for this member. Must resolve to the same value on every enabled member of the toolset.

            - `enabled: optional boolean or null`

              Whether this member is offered to the model. Default is per member, per the toolset's documentation. A member whose enabled resolves false is withheld from the served schema.

          - `read_page: optional BrowserReadPageConfig or null`

            `read_page`'s config overrides.

            - `defer_loading: optional boolean or null`

              Defer loading for this member. Must resolve to the same value on every enabled member of the toolset.

            - `enabled: optional boolean or null`

              Whether this member is offered to the model. Default is per member, per the toolset's documentation. A member whose enabled resolves false is withheld from the served schema.

          - `right_click: optional BrowserRightClickConfig or null`

            `right_click`'s config overrides.

            - `defer_loading: optional boolean or null`

              Defer loading for this member. Must resolve to the same value on every enabled member of the toolset.

            - `enabled: optional boolean or null`

              Whether this member is offered to the model. Default is per member, per the toolset's documentation. A member whose enabled resolves false is withheld from the served schema.

          - `screenshot: optional BrowserScreenshotConfig or null`

            `screenshot`'s config overrides.

            - `defer_loading: optional boolean or null`

              Defer loading for this member. Must resolve to the same value on every enabled member of the toolset.

            - `enabled: optional boolean or null`

              Whether this member is offered to the model. Default is per member, per the toolset's documentation. A member whose enabled resolves false is withheld from the served schema.

          - `scroll: optional BrowserScrollConfig or null`

            `scroll`'s config overrides.

            - `defer_loading: optional boolean or null`

              Defer loading for this member. Must resolve to the same value on every enabled member of the toolset.

            - `enabled: optional boolean or null`

              Whether this member is offered to the model. Default is per member, per the toolset's documentation. A member whose enabled resolves false is withheld from the served schema.

          - `scroll_to: optional BrowserScrollToConfig or null`

            `scroll_to`'s config overrides.

            - `defer_loading: optional boolean or null`

              Defer loading for this member. Must resolve to the same value on every enabled member of the toolset.

            - `enabled: optional boolean or null`

              Whether this member is offered to the model. Default is per member, per the toolset's documentation. A member whose enabled resolves false is withheld from the served schema.

          - `switch_tab: optional BrowserSwitchTabConfig or null`

            `switch_tab`'s config overrides.

            - `defer_loading: optional boolean or null`

              Defer loading for this member. Must resolve to the same value on every enabled member of the toolset.

            - `enabled: optional boolean or null`

              Whether this member is offered to the model. Default is per member, per the toolset's documentation. A member whose enabled resolves false is withheld from the served schema.

          - `triple_click: optional BrowserTripleClickConfig or null`

            `triple_click`'s config overrides.

            - `defer_loading: optional boolean or null`

              Defer loading for this member. Must resolve to the same value on every enabled member of the toolset.

            - `enabled: optional boolean or null`

              Whether this member is offered to the model. Default is per member, per the toolset's documentation. A member whose enabled resolves false is withheld from the served schema.

          - `wait: optional BrowserWaitConfig or null`

            `wait`'s config overrides.

            - `defer_loading: optional boolean or null`

              Defer loading for this member. Must resolve to the same value on every enabled member of the toolset.

            - `enabled: optional boolean or null`

              Whether this member is offered to the model. Default is per member, per the toolset's documentation. A member whose enabled resolves false is withheld from the served schema.

          - `zoom: optional BrowserZoomConfig or null`

            `zoom`'s config overrides.

            - `defer_loading: optional boolean or null`

              Defer loading for this member. Must resolve to the same value on every enabled member of the toolset.

            - `enabled: optional boolean or null`

              Whether this member is offered to the model. Default is per member, per the toolset's documentation. A member whose enabled resolves false is withheld from the served schema.

      - `MemoryTool20250818 object`

        - `type: "memory_20250818"`

        - `name: "memory"`

          Name of the tool.

          This is how the tool will be called by the model and in `tool_use` blocks.

        - `allowed_callers: optional array of "direct" or "code_execution_20250825" or "code_execution_20260120" or "code_execution_20260521"`

          - `"direct"`

          - `"code_execution_20250825"`

          - `"code_execution_20260120"`

          - `"code_execution_20260521"`

        - `cache_control: optional CacheControlEphemeral or null`

          Create a cache control breakpoint at this content block.

        - `defer_loading: optional boolean`

          If true, tool will not be included in initial system prompt. Only loaded when returned via tool_reference from tool search.

        - `input_examples: optional array of map[unknown]`

        - `strict: optional boolean`

          When true, guarantees schema validation on tool names and inputs

      - `ComputerToolset20260801 object`

        The computer toolset: a single `tools[]` entry (carrying no
        `name`) that declares the computer tool family. The model is
        served the family's tool with any members disabled via `configs`
        removed from its schema. Every member is enabled by default, zoom
        included. The single-tool options `display_number` and
        `enable_zoom` are not fields of a toolset entry — it carries only
        `type`, `configs`, and `cache_control`; zoom is controlled
        via `configs.zoom.enabled`.

        - `type: "computer_toolset_20260801"`

        - `cache_control: optional CacheControlEphemeral or null`

          Create a cache control breakpoint at this content block.

        - `configs: optional ComputerToolsetConfigs or null`

          Sparse per-member overrides, keyed by member name. Absent, null, and {} are equivalent; a member's defaults apply wherever its key is absent.

          - `type: optional ComputerTypeConfig or null`

            `type`'s config overrides.

            - `defer_loading: optional boolean or null`

              Defer loading for this member. Must resolve to the same value on every enabled member of the toolset.

            - `enabled: optional boolean or null`

              Whether this member is offered to the model. Default is per member, per the toolset's documentation. A member whose enabled resolves false is withheld from the served schema.

          - `cursor_position: optional ComputerCursorPositionConfig or null`

            `cursor_position`'s config overrides.

            - `defer_loading: optional boolean or null`

              Defer loading for this member. Must resolve to the same value on every enabled member of the toolset.

            - `enabled: optional boolean or null`

              Whether this member is offered to the model. Default is per member, per the toolset's documentation. A member whose enabled resolves false is withheld from the served schema.

          - `double_click: optional ComputerDoubleClickConfig or null`

            `double_click`'s config overrides.

            - `defer_loading: optional boolean or null`

              Defer loading for this member. Must resolve to the same value on every enabled member of the toolset.

            - `enabled: optional boolean or null`

              Whether this member is offered to the model. Default is per member, per the toolset's documentation. A member whose enabled resolves false is withheld from the served schema.

          - `hold_key: optional ComputerHoldKeyConfig or null`

            `hold_key`'s config overrides.

            - `defer_loading: optional boolean or null`

              Defer loading for this member. Must resolve to the same value on every enabled member of the toolset.

            - `enabled: optional boolean or null`

              Whether this member is offered to the model. Default is per member, per the toolset's documentation. A member whose enabled resolves false is withheld from the served schema.

          - `key: optional ComputerKeyConfig or null`

            `key`'s config overrides.

            - `defer_loading: optional boolean or null`

              Defer loading for this member. Must resolve to the same value on every enabled member of the toolset.

            - `enabled: optional boolean or null`

              Whether this member is offered to the model. Default is per member, per the toolset's documentation. A member whose enabled resolves false is withheld from the served schema.

          - `left_click: optional ComputerLeftClickConfig or null`

            `left_click`'s config overrides.

            - `defer_loading: optional boolean or null`

              Defer loading for this member. Must resolve to the same value on every enabled member of the toolset.

            - `enabled: optional boolean or null`

              Whether this member is offered to the model. Default is per member, per the toolset's documentation. A member whose enabled resolves false is withheld from the served schema.

          - `left_click_drag: optional ComputerLeftClickDragConfig or null`

            `left_click_drag`'s config overrides.

            - `defer_loading: optional boolean or null`

              Defer loading for this member. Must resolve to the same value on every enabled member of the toolset.

            - `enabled: optional boolean or null`

              Whether this member is offered to the model. Default is per member, per the toolset's documentation. A member whose enabled resolves false is withheld from the served schema.

          - `left_mouse_down: optional ComputerLeftMouseDownConfig or null`

            `left_mouse_down`'s config overrides.

            - `defer_loading: optional boolean or null`

              Defer loading for this member. Must resolve to the same value on every enabled member of the toolset.

            - `enabled: optional boolean or null`

              Whether this member is offered to the model. Default is per member, per the toolset's documentation. A member whose enabled resolves false is withheld from the served schema.

          - `left_mouse_up: optional ComputerLeftMouseUpConfig or null`

            `left_mouse_up`'s config overrides.

            - `defer_loading: optional boolean or null`

              Defer loading for this member. Must resolve to the same value on every enabled member of the toolset.

            - `enabled: optional boolean or null`

              Whether this member is offered to the model. Default is per member, per the toolset's documentation. A member whose enabled resolves false is withheld from the served schema.

          - `middle_click: optional ComputerMiddleClickConfig or null`

            `middle_click`'s config overrides.

            - `defer_loading: optional boolean or null`

              Defer loading for this member. Must resolve to the same value on every enabled member of the toolset.

            - `enabled: optional boolean or null`

              Whether this member is offered to the model. Default is per member, per the toolset's documentation. A member whose enabled resolves false is withheld from the served schema.

          - `mouse_move: optional ComputerMouseMoveConfig or null`

            `mouse_move`'s config overrides.

            - `defer_loading: optional boolean or null`

              Defer loading for this member. Must resolve to the same value on every enabled member of the toolset.

            - `enabled: optional boolean or null`

              Whether this member is offered to the model. Default is per member, per the toolset's documentation. A member whose enabled resolves false is withheld from the served schema.

          - `right_click: optional ComputerRightClickConfig or null`

            `right_click`'s config overrides.

            - `defer_loading: optional boolean or null`

              Defer loading for this member. Must resolve to the same value on every enabled member of the toolset.

            - `enabled: optional boolean or null`

              Whether this member is offered to the model. Default is per member, per the toolset's documentation. A member whose enabled resolves false is withheld from the served schema.

          - `screenshot: optional ComputerScreenshotConfig or null`

            `screenshot`'s config overrides.

            - `defer_loading: optional boolean or null`

              Defer loading for this member. Must resolve to the same value on every enabled member of the toolset.

            - `enabled: optional boolean or null`

              Whether this member is offered to the model. Default is per member, per the toolset's documentation. A member whose enabled resolves false is withheld from the served schema.

          - `scroll: optional ComputerScrollConfig or null`

            `scroll`'s config overrides.

            - `defer_loading: optional boolean or null`

              Defer loading for this member. Must resolve to the same value on every enabled member of the toolset.

            - `enabled: optional boolean or null`

              Whether this member is offered to the model. Default is per member, per the toolset's documentation. A member whose enabled resolves false is withheld from the served schema.

          - `triple_click: optional ComputerTripleClickConfig or null`

            `triple_click`'s config overrides.

            - `defer_loading: optional boolean or null`

              Defer loading for this member. Must resolve to the same value on every enabled member of the toolset.

            - `enabled: optional boolean or null`

              Whether this member is offered to the model. Default is per member, per the toolset's documentation. A member whose enabled resolves false is withheld from the served schema.

          - `wait: optional ComputerWaitConfig or null`

            `wait`'s config overrides.

            - `defer_loading: optional boolean or null`

              Defer loading for this member. Must resolve to the same value on every enabled member of the toolset.

            - `enabled: optional boolean or null`

              Whether this member is offered to the model. Default is per member, per the toolset's documentation. A member whose enabled resolves false is withheld from the served schema.

          - `zoom: optional ComputerZoomConfig or null`

            `zoom`'s config overrides.

            - `defer_loading: optional boolean or null`

              Defer loading for this member. Must resolve to the same value on every enabled member of the toolset.

            - `enabled: optional boolean or null`

              Whether this member is offered to the model. Default is per member, per the toolset's documentation. A member whose enabled resolves false is withheld from the served schema.

      - `ToolTextEditor20250124 object`

        - `type: "text_editor_20250124"`

        - `name: "str_replace_editor"`

          Name of the tool.

          This is how the tool will be called by the model and in `tool_use` blocks.

        - `allowed_callers: optional array of "direct" or "code_execution_20250825" or "code_execution_20260120" or "code_execution_20260521"`

          - `"direct"`

          - `"code_execution_20250825"`

          - `"code_execution_20260120"`

          - `"code_execution_20260521"`

        - `cache_control: optional CacheControlEphemeral or null`

          Create a cache control breakpoint at this content block.

        - `defer_loading: optional boolean`

          If true, tool will not be included in initial system prompt. Only loaded when returned via tool_reference from tool search.

        - `input_examples: optional array of map[unknown]`

        - `strict: optional boolean`

          When true, guarantees schema validation on tool names and inputs

      - `ToolTextEditor20250429 object`

        - `type: "text_editor_20250429"`

        - `name: "str_replace_based_edit_tool"`

          Name of the tool.

          This is how the tool will be called by the model and in `tool_use` blocks.

        - `allowed_callers: optional array of "direct" or "code_execution_20250825" or "code_execution_20260120" or "code_execution_20260521"`

          - `"direct"`

          - `"code_execution_20250825"`

          - `"code_execution_20260120"`

          - `"code_execution_20260521"`

        - `cache_control: optional CacheControlEphemeral or null`

          Create a cache control breakpoint at this content block.

        - `defer_loading: optional boolean`

          If true, tool will not be included in initial system prompt. Only loaded when returned via tool_reference from tool search.

        - `input_examples: optional array of map[unknown]`

        - `strict: optional boolean`

          When true, guarantees schema validation on tool names and inputs

      - `ToolTextEditor20250728 object`

        - `type: "text_editor_20250728"`

        - `name: "str_replace_based_edit_tool"`

          Name of the tool.

          This is how the tool will be called by the model and in `tool_use` blocks.

        - `allowed_callers: optional array of "direct" or "code_execution_20250825" or "code_execution_20260120" or "code_execution_20260521"`

          - `"direct"`

          - `"code_execution_20250825"`

          - `"code_execution_20260120"`

          - `"code_execution_20260521"`

        - `cache_control: optional CacheControlEphemeral or null`

          Create a cache control breakpoint at this content block.

        - `defer_loading: optional boolean`

          If true, tool will not be included in initial system prompt. Only loaded when returned via tool_reference from tool search.

        - `input_examples: optional array of map[unknown]`

        - `max_characters: optional number or null`

          Maximum number of characters to display when viewing a file. If not specified, defaults to displaying the full file.

          minimum: 1

        - `strict: optional boolean`

          When true, guarantees schema validation on tool names and inputs

      - `WebSearchTool20250305 object`

        - `type: "web_search_20250305"`

        - `name: "web_search"`

          Name of the tool.

          This is how the tool will be called by the model and in `tool_use` blocks.

        - `allowed_callers: optional array of "direct" or "code_execution_20250825" or "code_execution_20260120" or "code_execution_20260521"`

          - `"direct"`

          - `"code_execution_20250825"`

          - `"code_execution_20260120"`

          - `"code_execution_20260521"`

        - `allowed_domains: optional array of string or null`

          If provided, only these domains will be included in results. Cannot be used alongside `blocked_domains`.

        - `blocked_domains: optional array of string or null`

          If provided, these domains will never appear in results. Cannot be used alongside `allowed_domains`.

        - `cache_control: optional CacheControlEphemeral or null`

          Create a cache control breakpoint at this content block.

        - `defer_loading: optional boolean`

          If true, tool will not be included in initial system prompt. Only loaded when returned via tool_reference from tool search.

        - `max_uses: optional number or null`

          Maximum number of times the tool can be used in the API request.

          minimum: 1

        - `strict: optional boolean`

          When true, guarantees schema validation on tool names and inputs

        - `user_location: optional UserLocation or null`

          Parameters for the user's location. Used to provide more relevant search results.

          - `type: "approximate"`

          - `city: optional string or null`

            The city of the user.

            minLength: 1, maxLength: 255

          - `country: optional string or null`

            The two letter [ISO country code](https://en.wikipedia.org/wiki/ISO_3166-1_alpha-2) of the user.

            minLength: 2, maxLength: 2

          - `region: optional string or null`

            The region of the user.

            minLength: 1, maxLength: 255

          - `timezone: optional string or null`

            The [IANA timezone](https://nodatime.org/TimeZones) of the user.

            minLength: 1, maxLength: 255

      - `WebFetchTool20250910 object`

        - `type: "web_fetch_20250910"`

        - `name: "web_fetch"`

          Name of the tool.

          This is how the tool will be called by the model and in `tool_use` blocks.

        - `allowed_callers: optional array of "direct" or "code_execution_20250825" or "code_execution_20260120" or "code_execution_20260521"`

          - `"direct"`

          - `"code_execution_20250825"`

          - `"code_execution_20260120"`

          - `"code_execution_20260521"`

        - `allowed_domains: optional array of string or null`

          List of domains to allow fetching from

        - `blocked_domains: optional array of string or null`

          List of domains to block fetching from

        - `cache_control: optional CacheControlEphemeral or null`

          Create a cache control breakpoint at this content block.

        - `citations: optional CitationsConfigParam or null`

          Citations configuration for fetched documents. Citations are disabled by default.

        - `defer_loading: optional boolean`

          If true, tool will not be included in initial system prompt. Only loaded when returned via tool_reference from tool search.

        - `max_content_tokens: optional number or null`

          Maximum number of tokens used by including web page text content in the context. The limit is approximate and does not apply to binary content such as PDFs.

          minimum: 1

        - `max_uses: optional number or null`

          Maximum number of times the tool can be used in the API request.

          minimum: 1

        - `strict: optional boolean`

          When true, guarantees schema validation on tool names and inputs

        - `url_sources: optional WebFetchURLSources or null`

          Which sources contribute to the set of URLs the tool may fetch. Omitted means every source.

          - `client_tool_results: optional WebFetchURLSourceAll or WebFetchURLSourceNone or WebFetchURLSourceOnly or WebFetchURLSourceExcept`

            Which client tools' results contribute fetchable URLs: "all", "none", or an only or except list of client tool names from tools[].

            - `WebFetchURLSourceAll object`

              The `url_sources` variant under which a source contributes in
              full: every result of the tool filter's source, or all user input.

              - `type: "all"`

            - `WebFetchURLSourceNone object`

              The `url_sources` variant under which a source contributes nothing:
              no result of the tool filter's source, or no user input.

              - `type: "none"`

            - `WebFetchURLSourceOnly object`

              The tool filter variant under which only the named tools' results
              contribute.

              - `type: "only"`

              - `tools: array of WebFetchURLSourceToolReference`

                - `type: "tool_reference"`

                - `name: string`

            - `WebFetchURLSourceExcept object`

              The tool filter variant under which every result but the named
              tools' contributes.

              - `type: "except"`

              - `tools: array of WebFetchURLSourceToolReference`

                - `type: "tool_reference"`

                - `name: string`

          - `server_tool_results: optional WebFetchURLSourceAll or WebFetchURLSourceNone or WebFetchURLSourceOnly or WebFetchURLSourceExcept`

            Which server tools' results contribute fetchable URLs: "all", "none", or an only or except list of server tool names from tools[]; only web_search and web_fetch results ever contribute.

            - `WebFetchURLSourceAll object`

              The `url_sources` variant under which a source contributes in
              full: every result of the tool filter's source, or all user input.

            - `WebFetchURLSourceNone object`

              The `url_sources` variant under which a source contributes nothing:
              no result of the tool filter's source, or no user input.

            - `WebFetchURLSourceOnly object`

              The tool filter variant under which only the named tools' results
              contribute.

            - `WebFetchURLSourceExcept object`

              The tool filter variant under which every result but the named
              tools' contributes.

          - `user_input: optional WebFetchURLSourceAll or WebFetchURLSourceNone`

            Whether URLs in user messages are fetchable: "all" or "none".

            - `WebFetchURLSourceAll object`

              The `url_sources` variant under which a source contributes in
              full: every result of the tool filter's source, or all user input.

            - `WebFetchURLSourceNone object`

              The `url_sources` variant under which a source contributes nothing:
              no result of the tool filter's source, or no user input.

      - `WebSearchTool20260209 object`

        - `type: "web_search_20260209"`

        - `name: "web_search"`

          Name of the tool.

          This is how the tool will be called by the model and in `tool_use` blocks.

        - `allowed_callers: optional array of "direct" or "code_execution_20250825" or "code_execution_20260120" or "code_execution_20260521"`

          - `"direct"`

          - `"code_execution_20250825"`

          - `"code_execution_20260120"`

          - `"code_execution_20260521"`

        - `allowed_domains: optional array of string or null`

          If provided, only these domains will be included in results. Cannot be used alongside `blocked_domains`.

        - `blocked_domains: optional array of string or null`

          If provided, these domains will never appear in results. Cannot be used alongside `allowed_domains`.

        - `cache_control: optional CacheControlEphemeral or null`

          Create a cache control breakpoint at this content block.

        - `defer_loading: optional boolean`

          If true, tool will not be included in initial system prompt. Only loaded when returned via tool_reference from tool search.

        - `max_uses: optional number or null`

          Maximum number of times the tool can be used in the API request.

          minimum: 1

        - `strict: optional boolean`

          When true, guarantees schema validation on tool names and inputs

        - `user_location: optional UserLocation or null`

          Parameters for the user's location. Used to provide more relevant search results.

      - `WebFetchTool20260209 object`

        - `type: "web_fetch_20260209"`

        - `name: "web_fetch"`

          Name of the tool.

          This is how the tool will be called by the model and in `tool_use` blocks.

        - `allowed_callers: optional array of "direct" or "code_execution_20250825" or "code_execution_20260120" or "code_execution_20260521"`

          - `"direct"`

          - `"code_execution_20250825"`

          - `"code_execution_20260120"`

          - `"code_execution_20260521"`

        - `allowed_domains: optional array of string or null`

          List of domains to allow fetching from

        - `blocked_domains: optional array of string or null`

          List of domains to block fetching from

        - `cache_control: optional CacheControlEphemeral or null`

          Create a cache control breakpoint at this content block.

        - `citations: optional CitationsConfigParam or null`

          Citations configuration for fetched documents. Citations are disabled by default.

        - `defer_loading: optional boolean`

          If true, tool will not be included in initial system prompt. Only loaded when returned via tool_reference from tool search.

        - `max_content_tokens: optional number or null`

          Maximum number of tokens used by including web page text content in the context. The limit is approximate and does not apply to binary content such as PDFs.

          minimum: 1

        - `max_uses: optional number or null`

          Maximum number of times the tool can be used in the API request.

          minimum: 1

        - `strict: optional boolean`

          When true, guarantees schema validation on tool names and inputs

        - `url_sources: optional WebFetchURLSources or null`

          Which sources contribute to the set of URLs the tool may fetch. Omitted means every source.

      - `WebFetchTool20260309 object`

        Web fetch tool with use_cache parameter for bypassing cached content.

        - `type: "web_fetch_20260309"`

        - `name: "web_fetch"`

          Name of the tool.

          This is how the tool will be called by the model and in `tool_use` blocks.

        - `allowed_callers: optional array of "direct" or "code_execution_20250825" or "code_execution_20260120" or "code_execution_20260521"`

          - `"direct"`

          - `"code_execution_20250825"`

          - `"code_execution_20260120"`

          - `"code_execution_20260521"`

        - `allowed_domains: optional array of string or null`

          List of domains to allow fetching from

        - `blocked_domains: optional array of string or null`

          List of domains to block fetching from

        - `cache_control: optional CacheControlEphemeral or null`

          Create a cache control breakpoint at this content block.

        - `citations: optional CitationsConfigParam or null`

          Citations configuration for fetched documents. Citations are disabled by default.

        - `defer_loading: optional boolean`

          If true, tool will not be included in initial system prompt. Only loaded when returned via tool_reference from tool search.

        - `max_content_tokens: optional number or null`

          Maximum number of tokens used by including web page text content in the context. The limit is approximate and does not apply to binary content such as PDFs.

          minimum: 1

        - `max_uses: optional number or null`

          Maximum number of times the tool can be used in the API request.

          minimum: 1

        - `strict: optional boolean`

          When true, guarantees schema validation on tool names and inputs

        - `url_sources: optional WebFetchURLSources or null`

          Which sources contribute to the set of URLs the tool may fetch. Omitted means every source.

        - `use_cache: optional boolean`

          Whether to use cached content. Set to false to bypass the cache and fetch fresh content. Only set to false when the user explicitly requests fresh content or when fetching rapidly-changing sources.

      - `WebSearchTool20260318 object`

        - `type: "web_search_20260318"`

        - `name: "web_search"`

          Name of the tool.

          This is how the tool will be called by the model and in `tool_use` blocks.

        - `allowed_callers: optional array of "direct" or "code_execution_20250825" or "code_execution_20260120" or "code_execution_20260521"`

          - `"direct"`

          - `"code_execution_20250825"`

          - `"code_execution_20260120"`

          - `"code_execution_20260521"`

        - `allowed_domains: optional array of string or null`

          If provided, only these domains will be included in results. Cannot be used alongside `blocked_domains`.

        - `blocked_domains: optional array of string or null`

          If provided, these domains will never appear in results. Cannot be used alongside `allowed_domains`.

        - `cache_control: optional CacheControlEphemeral or null`

          Create a cache control breakpoint at this content block.

        - `defer_loading: optional boolean`

          If true, tool will not be included in initial system prompt. Only loaded when returned via tool_reference from tool search.

        - `max_uses: optional number or null`

          Maximum number of times the tool can be used in the API request.

          minimum: 1

        - `response_inclusion: optional "full" or "excluded"`

          How this tool's result blocks appear in the API response when the result was consumed by a completed code_execution call in the same turn. 'full' returns the complete content (default). 'excluded' drops the nested server_tool_use and result block pair entirely. Results from direct calls, or from code_execution calls that paused before completing, are always returned in full so they can be sent back on the next turn.

          - `"full"`

          - `"excluded"`

        - `strict: optional boolean`

          When true, guarantees schema validation on tool names and inputs

        - `user_location: optional UserLocation or null`

          Parameters for the user's location. Used to provide more relevant search results.

      - `WebFetchTool20260318 object`

        - `type: "web_fetch_20260318"`

        - `name: "web_fetch"`

          Name of the tool.

          This is how the tool will be called by the model and in `tool_use` blocks.

        - `allowed_callers: optional array of "direct" or "code_execution_20250825" or "code_execution_20260120" or "code_execution_20260521"`

          - `"direct"`

          - `"code_execution_20250825"`

          - `"code_execution_20260120"`

          - `"code_execution_20260521"`

        - `allowed_domains: optional array of string or null`

          List of domains to allow fetching from

        - `blocked_domains: optional array of string or null`

          List of domains to block fetching from

        - `cache_control: optional CacheControlEphemeral or null`

          Create a cache control breakpoint at this content block.

        - `citations: optional CitationsConfigParam or null`

          Citations configuration for fetched documents. Citations are disabled by default.

        - `defer_loading: optional boolean`

          If true, tool will not be included in initial system prompt. Only loaded when returned via tool_reference from tool search.

        - `max_content_tokens: optional number or null`

          Maximum number of tokens used by including web page text content in the context. The limit is approximate and does not apply to binary content such as PDFs.

          minimum: 1

        - `max_uses: optional number or null`

          Maximum number of times the tool can be used in the API request.

          minimum: 1

        - `response_inclusion: optional "full" or "excluded"`

          How this tool's result blocks appear in the API response when the result was consumed by a completed code_execution call in the same turn. 'full' returns the complete content (default). 'excluded' drops the nested server_tool_use and result block pair entirely. Results from direct calls, or from code_execution calls that paused before completing, are always returned in full so they can be sent back on the next turn.

          - `"full"`

          - `"excluded"`

        - `strict: optional boolean`

          When true, guarantees schema validation on tool names and inputs

        - `url_sources: optional WebFetchURLSources or null`

          Which sources contribute to the set of URLs the tool may fetch. Omitted means every source.

        - `use_cache: optional boolean`

          Whether to use cached content. Set to false to bypass the cache and fetch fresh content. Only set to false when the user explicitly requests fresh content or when fetching rapidly-changing sources.

      - `ToolSearchToolBM25_20251119 object`

        - `type: "tool_search_tool_bm25_20251119" or "tool_search_tool_bm25"`

          - `"tool_search_tool_bm25_20251119"`

          - `"tool_search_tool_bm25"`

        - `name: "tool_search_tool_bm25"`

          Name of the tool.

          This is how the tool will be called by the model and in `tool_use` blocks.

        - `allowed_callers: optional array of "direct" or "code_execution_20250825" or "code_execution_20260120" or "code_execution_20260521"`

          - `"direct"`

          - `"code_execution_20250825"`

          - `"code_execution_20260120"`

          - `"code_execution_20260521"`

        - `cache_control: optional CacheControlEphemeral or null`

          Create a cache control breakpoint at this content block.

        - `defer_loading: optional boolean`

          If true, tool will not be included in initial system prompt. Only loaded when returned via tool_reference from tool search.

        - `strict: optional boolean`

          When true, guarantees schema validation on tool names and inputs

      - `ToolSearchToolRegex20251119 object`

        - `type: "tool_search_tool_regex_20251119" or "tool_search_tool_regex"`

          - `"tool_search_tool_regex_20251119"`

          - `"tool_search_tool_regex"`

        - `name: "tool_search_tool_regex"`

          Name of the tool.

          This is how the tool will be called by the model and in `tool_use` blocks.

        - `allowed_callers: optional array of "direct" or "code_execution_20250825" or "code_execution_20260120" or "code_execution_20260521"`

          - `"direct"`

          - `"code_execution_20250825"`

          - `"code_execution_20260120"`

          - `"code_execution_20260521"`

        - `cache_control: optional CacheControlEphemeral or null`

          Create a cache control breakpoint at this content block.

        - `defer_loading: optional boolean`

          If true, tool will not be included in initial system prompt. Only loaded when returned via tool_reference from tool search.

        - `strict: optional boolean`

          When true, guarantees schema validation on tool names and inputs

      - `WaitTool20261101 object`

        The tool that the model calls when it has nothing to do until a running
        tool call has a result.

        Declare it from the first request of a conversation, so that `tools` does not
        change midway. A request must declare it once `messages` holds a `tool_result`
        whose `status` is `running`, or a later result for the same call.

        The API does not wait. After a `wait` call, send your next request when a
        result is ready, or when any `timeout_seconds` in the `wait` call's input or
        your `max_wait_seconds` has passed. In that request, answer the `wait` call
        with a `tool_result` of its own, and send each ready result as a `tool_result`
        with the `tool_use_id` of the call that it belongs to.

        - `type: "wait_20261101"`

        - `name: "wait"`

          Name of the tool.

          This is how the tool will be called by the model and in `tool_use` blocks.

        - `cache_control: optional CacheControlEphemeral or null`

          Create a cache control breakpoint at this content block.

        - `max_wait_seconds: optional number`

          The longest that one wait may last, in seconds. The model is told this limit. The API does not enforce it, so your code must end the wait.

          minimum: 1, maximum: 86400

### Returns

- `MessageBatch object`

  - `type: "message_batch"`

    Object type.

    For Message Batches, this is always `"message_batch"`.

    default: message_batch

  - `id: string`

    Unique object identifier.

    The format and length of IDs may change over time.

  - `archived_at: string or null`

    RFC 3339 datetime string representing the time at which the Message Batch was archived and its results became unavailable.

    format: date-time

  - `cancel_initiated_at: string or null`

    RFC 3339 datetime string representing the time at which cancellation was initiated for the Message Batch. Specified only if cancellation was initiated.

    format: date-time

  - `created_at: string`

    RFC 3339 datetime string representing the time at which the Message Batch was created.

    format: date-time

  - `ended_at: string or null`

    RFC 3339 datetime string representing the time at which processing for the Message Batch ended. Specified only once processing ends.

    Processing ends when every request in a Message Batch has either succeeded, errored, canceled, or expired.

    format: date-time

  - `expires_at: string`

    RFC 3339 datetime string representing the time at which the Message Batch will expire and end processing, which is 24 hours after creation.

    format: date-time

  - `processing_status: "in_progress" or "canceling" or "ended"`

    Processing status of the Message Batch.

    - `"in_progress"`

    - `"canceling"`

    - `"ended"`

  - `request_counts: MessageBatchRequestCounts`

    Tallies requests within the Message Batch, categorized by their status.

    Requests start as `processing` and move to one of the other statuses only once processing of the entire batch ends. The sum of all values always matches the total number of requests in the batch.

    - `canceled: number`

      Number of requests in the Message Batch that have been canceled.

      This is zero until processing of the entire Message Batch has ended.

      default: 0

    - `errored: number`

      Number of requests in the Message Batch that encountered an error.

      This is zero until processing of the entire Message Batch has ended.

      default: 0

    - `expired: number`

      Number of requests in the Message Batch that have expired.

      This is zero until processing of the entire Message Batch has ended.

      default: 0

    - `processing: number`

      Number of requests in the Message Batch that are processing.

      default: 0

    - `succeeded: number`

      Number of requests in the Message Batch that have completed successfully.

      This is zero until processing of the entire Message Batch has ended.

      default: 0

  - `results_url: string or null`

    URL to a `.jsonl` file containing the results of the Message Batch requests. Specified only once processing ends.

    Results in the file are not guaranteed to be in the same order as requests. Use the `custom_id` field to match results to requests.

### Errors

Any method can also return the general [HTTP errors](https://platform.claude.com/docs/en/api/errors?sdk=http).

Each code below is the value of `error.details.error_code` in the response body.

- `claude_code_key_creator_not_member` (HTTP status 400)

  The API key belongs to the Claude Code workspace, and the user who created it is no longer a member of the organization or of that workspace.

- `cmek_key_disabled` (HTTP status 400)

  The workspace's customer-managed encryption key is disabled or revoked. Re-enable the key, then retry.

- `organization_on_hold` (HTTP status 400)

  Anthropic has disabled the organization for trust and safety reasons. An organization disabled for any other reason, such as billing, does not get this code. `appeal_url`, when present, is where the organization can appeal.

- `workspace_human_review_disabled` (HTTP status 400)

  The request's Workspace has Human Review turned off, and this operation is not available there. Use a Workspace with Human Review on.

- `linked_billing_required` (HTTP status 403)

  The organization can only send requests that are billed to a customer through Linked billing. This request doesn't bill a user profile, or it bills one that's linked to the organization itself. Set `billing_policy.bill_to` to `"user_profile"` and name the customer's user profile in the `anthropic-user-profile-id` header.

- `enforced_spend_limit_reached` (HTTP status 429)

  The organization has crossed the monthly API usage threshold of its API tier.

### Example

```bash
curl https://api.anthropic.com/v1/messages/batches \
    -H 'Content-Type: application/json' \
    -H 'anthropic-version: 2026-10-21' \
    -H "Authorization: Bearer $ANTHROPIC_API_KEY" \
    -d '{
          "requests": [
            {
              "custom_id": "my-custom-id-1",
              "params": {
                "max_tokens": 1024,
                "messages": [
                  {
                    "content": "Hello, world",
                    "role": "user"
                  }
                ],
                "model": "claude-opus-5-5"
              }
            }
          ]
        }'
```

#### Response (200)

```json
{
  "id": "msgbatch_013Zva2CMHLNnXjNJJKqJ2EF",
  "archived_at": "2024-08-20T18:37:24.100435Z",
  "cancel_initiated_at": "2024-08-20T18:37:24.100435Z",
  "created_at": "2024-08-20T18:37:24.100435Z",
  "ended_at": "2024-08-20T18:37:24.100435Z",
  "expires_at": "2024-08-20T18:37:24.100435Z",
  "processing_status": "in_progress",
  "request_counts": {
    "canceled": 10,
    "errored": 30,
    "expired": 10,
    "processing": 100,
    "succeeded": 50
  },
  "results_url": "https://api.anthropic.com/v1/messages/batches/msgbatch_013Zva2CMHLNnXjNJJKqJ2EF/results",
  "type": "message_batch"
}
```

### Example (Claude Platform on AWS)

```bash
curl https://aws-external-anthropic.$AWS_REGION.api.aws/v1/messages/batches \
    -H 'Content-Type: application/json' \
    -H 'anthropic-version: 2026-10-21' \
    --aws-sigv4 "aws:amz:$AWS_REGION:aws-external-anthropic" \
    --user "$AWS_ACCESS_KEY_ID:$AWS_SECRET_ACCESS_KEY" \
    -H "x-amz-security-token: $AWS_SESSION_TOKEN" \
    -H "anthropic-workspace-id: $ANTHROPIC_AWS_WORKSPACE_ID" \
    -d '{
          "requests": [
            {
              "custom_id": "my-custom-id-1",
              "params": {
                "max_tokens": 1024,
                "messages": [
                  {
                    "content": "Hello, world",
                    "role": "user"
                  }
                ],
                "model": "claude-opus-5-5"
              }
            }
          ]
        }'
```

### Example (Google Cloud, Anthropic managed)

```bash
curl https://claude.googleapis.com/v1/projects/$ANTHROPIC_GOOGLE_CLOUD_PROJECT/locations/global/workspaces/$ANTHROPIC_GOOGLE_CLOUD_WORKSPACE_ID/invoke/v1/messages/batches \
    -H 'Content-Type: application/json' \
    -H 'anthropic-version: 2026-10-21' \
    -H "Authorization: Bearer $(gcloud auth application-default print-access-token)" \
    -d '{
          "requests": [
            {
              "custom_id": "my-custom-id-1",
              "params": {
                "max_tokens": 1024,
                "messages": [
                  {
                    "content": "Hello, world",
                    "role": "user"
                  }
                ],
                "model": "claude-opus-5-5"
              }
            }
          ]
        }'
```

## Retrieve a Message Batch

**GET** `/v1/messages/batches/{message_batch_id}`

This endpoint is idempotent and can be used to poll for Message Batch completion. To access the results of a Message Batch, make a request to the `results_url` field in the response.

Learn more about the Message Batches API in our [user guide](https://platform.claude.com/docs/en/build-with-claude/batch-processing?sdk=http)

### Path parameters

- `message_batch_id: string`

  ID of the Message Batch.

### Headers

- `"anthropic-version": optional string`

  The version of the Claude API you want to use.

  Read more about versioning and our version history [here](https://platform.claude.com/docs/en/api/versioning?sdk=http).

- `"anthropic-workspace-id": optional string`

  Optional header to select the Workspace for this request. The value is a Workspace ID (for example, `wrkspc_011CZkZaBF1tNoB5wlCeusgy`).

  Only needed for credentials that can act on more than one Workspace. A credential that belongs to a specific Workspace may omit it; if sent, it must match that Workspace.

### Returns

- `MessageBatch object`

  - `type: "message_batch"`

    Object type.

    For Message Batches, this is always `"message_batch"`.

    default: message_batch

  - `id: string`

    Unique object identifier.

    The format and length of IDs may change over time.

  - `archived_at: string or null`

    RFC 3339 datetime string representing the time at which the Message Batch was archived and its results became unavailable.

    format: date-time

  - `cancel_initiated_at: string or null`

    RFC 3339 datetime string representing the time at which cancellation was initiated for the Message Batch. Specified only if cancellation was initiated.

    format: date-time

  - `created_at: string`

    RFC 3339 datetime string representing the time at which the Message Batch was created.

    format: date-time

  - `ended_at: string or null`

    RFC 3339 datetime string representing the time at which processing for the Message Batch ended. Specified only once processing ends.

    Processing ends when every request in a Message Batch has either succeeded, errored, canceled, or expired.

    format: date-time

  - `expires_at: string`

    RFC 3339 datetime string representing the time at which the Message Batch will expire and end processing, which is 24 hours after creation.

    format: date-time

  - `processing_status: "in_progress" or "canceling" or "ended"`

    Processing status of the Message Batch.

    - `"in_progress"`

    - `"canceling"`

    - `"ended"`

  - `request_counts: MessageBatchRequestCounts`

    Tallies requests within the Message Batch, categorized by their status.

    Requests start as `processing` and move to one of the other statuses only once processing of the entire batch ends. The sum of all values always matches the total number of requests in the batch.

    - `canceled: number`

      Number of requests in the Message Batch that have been canceled.

      This is zero until processing of the entire Message Batch has ended.

      default: 0

    - `errored: number`

      Number of requests in the Message Batch that encountered an error.

      This is zero until processing of the entire Message Batch has ended.

      default: 0

    - `expired: number`

      Number of requests in the Message Batch that have expired.

      This is zero until processing of the entire Message Batch has ended.

      default: 0

    - `processing: number`

      Number of requests in the Message Batch that are processing.

      default: 0

    - `succeeded: number`

      Number of requests in the Message Batch that have completed successfully.

      This is zero until processing of the entire Message Batch has ended.

      default: 0

  - `results_url: string or null`

    URL to a `.jsonl` file containing the results of the Message Batch requests. Specified only once processing ends.

    Results in the file are not guaranteed to be in the same order as requests. Use the `custom_id` field to match results to requests.

### Errors

Any method can also return the general [HTTP errors](https://platform.claude.com/docs/en/api/errors?sdk=http).

Each code below is the value of `error.details.error_code` in the response body.

- `claude_code_key_creator_not_member` (HTTP status 400)

  The API key belongs to the Claude Code workspace, and the user who created it is no longer a member of the organization or of that workspace.

- `organization_on_hold` (HTTP status 400)

  Anthropic has disabled the organization for trust and safety reasons. An organization disabled for any other reason, such as billing, does not get this code. `appeal_url`, when present, is where the organization can appeal.

### Example

```bash
curl https://api.anthropic.com/v1/messages/batches/$MESSAGE_BATCH_ID \
    -H 'anthropic-version: 2026-10-21' \
    -H "Authorization: Bearer $ANTHROPIC_API_KEY"
```

#### Response (200)

```json
{
  "id": "msgbatch_013Zva2CMHLNnXjNJJKqJ2EF",
  "archived_at": "2024-08-20T18:37:24.100435Z",
  "cancel_initiated_at": "2024-08-20T18:37:24.100435Z",
  "created_at": "2024-08-20T18:37:24.100435Z",
  "ended_at": "2024-08-20T18:37:24.100435Z",
  "expires_at": "2024-08-20T18:37:24.100435Z",
  "processing_status": "in_progress",
  "request_counts": {
    "canceled": 10,
    "errored": 30,
    "expired": 10,
    "processing": 100,
    "succeeded": 50
  },
  "results_url": "https://api.anthropic.com/v1/messages/batches/msgbatch_013Zva2CMHLNnXjNJJKqJ2EF/results",
  "type": "message_batch"
}
```

### Example (Claude Platform on AWS)

```bash
curl https://aws-external-anthropic.$AWS_REGION.api.aws/v1/messages/batches/$MESSAGE_BATCH_ID \
    -H 'anthropic-version: 2026-10-21' \
    --aws-sigv4 "aws:amz:$AWS_REGION:aws-external-anthropic" \
    --user "$AWS_ACCESS_KEY_ID:$AWS_SECRET_ACCESS_KEY" \
    -H "x-amz-security-token: $AWS_SESSION_TOKEN" \
    -H "anthropic-workspace-id: $ANTHROPIC_AWS_WORKSPACE_ID"
```

### Example (Google Cloud, Anthropic managed)

```bash
curl https://claude.googleapis.com/v1/projects/$ANTHROPIC_GOOGLE_CLOUD_PROJECT/locations/global/workspaces/$ANTHROPIC_GOOGLE_CLOUD_WORKSPACE_ID/invoke/v1/messages/batches/$MESSAGE_BATCH_ID \
    -H 'anthropic-version: 2026-10-21' \
    -H "Authorization: Bearer $(gcloud auth application-default print-access-token)"
```

## List Message Batches

**GET** `/v1/messages/batches`

List all Message Batches within a Workspace. Most recently created batches are returned first.

Learn more about the Message Batches API in our [user guide](https://platform.claude.com/docs/en/build-with-claude/batch-processing?sdk=http)

### Query parameters

- `after_id: optional string`

  ID of the object to use as a cursor for pagination. When provided, returns the page of results immediately after this object.

- `before_id: optional string`

  ID of the object to use as a cursor for pagination. When provided, returns the page of results immediately before this object.

- `limit: optional number`

  Number of items to return per page.

  Defaults to `20`. Ranges from `1` to `1000`.

  default: 20, minimum: 1, maximum: 1000

### Headers

- `"anthropic-version": optional string`

  The version of the Claude API you want to use.

  Read more about versioning and our version history [here](https://platform.claude.com/docs/en/api/versioning?sdk=http).

- `"anthropic-workspace-id": optional string`

  Optional header to select the Workspace for this request. The value is a Workspace ID (for example, `wrkspc_011CZkZaBF1tNoB5wlCeusgy`).

  Only needed for credentials that can act on more than one Workspace. A credential that belongs to a specific Workspace may omit it; if sent, it must match that Workspace.

### Returns

- `data: array of MessageBatch`

  - `type: "message_batch"`

    Object type.

    For Message Batches, this is always `"message_batch"`.

    default: message_batch

  - `id: string`

    Unique object identifier.

    The format and length of IDs may change over time.

  - `archived_at: string or null`

    RFC 3339 datetime string representing the time at which the Message Batch was archived and its results became unavailable.

    format: date-time

  - `cancel_initiated_at: string or null`

    RFC 3339 datetime string representing the time at which cancellation was initiated for the Message Batch. Specified only if cancellation was initiated.

    format: date-time

  - `created_at: string`

    RFC 3339 datetime string representing the time at which the Message Batch was created.

    format: date-time

  - `ended_at: string or null`

    RFC 3339 datetime string representing the time at which processing for the Message Batch ended. Specified only once processing ends.

    Processing ends when every request in a Message Batch has either succeeded, errored, canceled, or expired.

    format: date-time

  - `expires_at: string`

    RFC 3339 datetime string representing the time at which the Message Batch will expire and end processing, which is 24 hours after creation.

    format: date-time

  - `processing_status: "in_progress" or "canceling" or "ended"`

    Processing status of the Message Batch.

    - `"in_progress"`

    - `"canceling"`

    - `"ended"`

  - `request_counts: MessageBatchRequestCounts`

    Tallies requests within the Message Batch, categorized by their status.

    Requests start as `processing` and move to one of the other statuses only once processing of the entire batch ends. The sum of all values always matches the total number of requests in the batch.

    - `canceled: number`

      Number of requests in the Message Batch that have been canceled.

      This is zero until processing of the entire Message Batch has ended.

      default: 0

    - `errored: number`

      Number of requests in the Message Batch that encountered an error.

      This is zero until processing of the entire Message Batch has ended.

      default: 0

    - `expired: number`

      Number of requests in the Message Batch that have expired.

      This is zero until processing of the entire Message Batch has ended.

      default: 0

    - `processing: number`

      Number of requests in the Message Batch that are processing.

      default: 0

    - `succeeded: number`

      Number of requests in the Message Batch that have completed successfully.

      This is zero until processing of the entire Message Batch has ended.

      default: 0

  - `results_url: string or null`

    URL to a `.jsonl` file containing the results of the Message Batch requests. Specified only once processing ends.

    Results in the file are not guaranteed to be in the same order as requests. Use the `custom_id` field to match results to requests.

- `first_id: string or null`

  First ID in the `data` list. Can be used as the `before_id` for the previous page.

- `has_more: boolean`

  Indicates if there are more results in the requested page direction.

- `last_id: string or null`

  Last ID in the `data` list. Can be used as the `after_id` for the next page.

### Errors

Any method can also return the general [HTTP errors](https://platform.claude.com/docs/en/api/errors?sdk=http).

Each code below is the value of `error.details.error_code` in the response body.

- `claude_code_key_creator_not_member` (HTTP status 400)

  The API key belongs to the Claude Code workspace, and the user who created it is no longer a member of the organization or of that workspace.

- `organization_on_hold` (HTTP status 400)

  Anthropic has disabled the organization for trust and safety reasons. An organization disabled for any other reason, such as billing, does not get this code. `appeal_url`, when present, is where the organization can appeal.

### Example

```bash
curl https://api.anthropic.com/v1/messages/batches \
    -H 'anthropic-version: 2026-10-21' \
    -H "Authorization: Bearer $ANTHROPIC_API_KEY"
```

#### Response (200)

```json
{
  "data": [
    {
      "id": "msgbatch_013Zva2CMHLNnXjNJJKqJ2EF",
      "archived_at": "2024-08-20T18:37:24.100435Z",
      "cancel_initiated_at": "2024-08-20T18:37:24.100435Z",
      "created_at": "2024-08-20T18:37:24.100435Z",
      "ended_at": "2024-08-20T18:37:24.100435Z",
      "expires_at": "2024-08-20T18:37:24.100435Z",
      "processing_status": "in_progress",
      "request_counts": {
        "canceled": 10,
        "errored": 30,
        "expired": 10,
        "processing": 100,
        "succeeded": 50
      },
      "results_url": "https://api.anthropic.com/v1/messages/batches/msgbatch_013Zva2CMHLNnXjNJJKqJ2EF/results",
      "type": "message_batch"
    }
  ],
  "first_id": "first_id",
  "has_more": true,
  "last_id": "last_id"
}
```

### Example (Claude Platform on AWS)

```bash
curl https://aws-external-anthropic.$AWS_REGION.api.aws/v1/messages/batches \
    -H 'anthropic-version: 2026-10-21' \
    --aws-sigv4 "aws:amz:$AWS_REGION:aws-external-anthropic" \
    --user "$AWS_ACCESS_KEY_ID:$AWS_SECRET_ACCESS_KEY" \
    -H "x-amz-security-token: $AWS_SESSION_TOKEN" \
    -H "anthropic-workspace-id: $ANTHROPIC_AWS_WORKSPACE_ID"
```

### Example (Google Cloud, Anthropic managed)

```bash
curl https://claude.googleapis.com/v1/projects/$ANTHROPIC_GOOGLE_CLOUD_PROJECT/locations/global/workspaces/$ANTHROPIC_GOOGLE_CLOUD_WORKSPACE_ID/invoke/v1/messages/batches \
    -H 'anthropic-version: 2026-10-21' \
    -H "Authorization: Bearer $(gcloud auth application-default print-access-token)"
```

## Cancel a Message Batch

**POST** `/v1/messages/batches/{message_batch_id}/cancel`

Batches may be canceled any time before processing ends. Once cancellation is initiated, the batch enters a `canceling` state, at which time the system may complete any in-progress, non-interruptible requests before finalizing cancellation.

The number of canceled requests is specified in `request_counts`. To determine which requests were canceled, check the individual results within the batch. Note that cancellation may not result in any canceled requests if they were non-interruptible.

Learn more about the Message Batches API in our [user guide](https://platform.claude.com/docs/en/build-with-claude/batch-processing?sdk=http)

### Path parameters

- `message_batch_id: string`

  ID of the Message Batch.

### Headers

- `"anthropic-version": optional string`

  The version of the Claude API you want to use.

  Read more about versioning and our version history [here](https://platform.claude.com/docs/en/api/versioning?sdk=http).

- `"anthropic-workspace-id": optional string`

  Optional header to select the Workspace for this request. The value is a Workspace ID (for example, `wrkspc_011CZkZaBF1tNoB5wlCeusgy`).

  Only needed for credentials that can act on more than one Workspace. A credential that belongs to a specific Workspace may omit it; if sent, it must match that Workspace.

### Returns

- `MessageBatch object`

  - `type: "message_batch"`

    Object type.

    For Message Batches, this is always `"message_batch"`.

    default: message_batch

  - `id: string`

    Unique object identifier.

    The format and length of IDs may change over time.

  - `archived_at: string or null`

    RFC 3339 datetime string representing the time at which the Message Batch was archived and its results became unavailable.

    format: date-time

  - `cancel_initiated_at: string or null`

    RFC 3339 datetime string representing the time at which cancellation was initiated for the Message Batch. Specified only if cancellation was initiated.

    format: date-time

  - `created_at: string`

    RFC 3339 datetime string representing the time at which the Message Batch was created.

    format: date-time

  - `ended_at: string or null`

    RFC 3339 datetime string representing the time at which processing for the Message Batch ended. Specified only once processing ends.

    Processing ends when every request in a Message Batch has either succeeded, errored, canceled, or expired.

    format: date-time

  - `expires_at: string`

    RFC 3339 datetime string representing the time at which the Message Batch will expire and end processing, which is 24 hours after creation.

    format: date-time

  - `processing_status: "in_progress" or "canceling" or "ended"`

    Processing status of the Message Batch.

    - `"in_progress"`

    - `"canceling"`

    - `"ended"`

  - `request_counts: MessageBatchRequestCounts`

    Tallies requests within the Message Batch, categorized by their status.

    Requests start as `processing` and move to one of the other statuses only once processing of the entire batch ends. The sum of all values always matches the total number of requests in the batch.

    - `canceled: number`

      Number of requests in the Message Batch that have been canceled.

      This is zero until processing of the entire Message Batch has ended.

      default: 0

    - `errored: number`

      Number of requests in the Message Batch that encountered an error.

      This is zero until processing of the entire Message Batch has ended.

      default: 0

    - `expired: number`

      Number of requests in the Message Batch that have expired.

      This is zero until processing of the entire Message Batch has ended.

      default: 0

    - `processing: number`

      Number of requests in the Message Batch that are processing.

      default: 0

    - `succeeded: number`

      Number of requests in the Message Batch that have completed successfully.

      This is zero until processing of the entire Message Batch has ended.

      default: 0

  - `results_url: string or null`

    URL to a `.jsonl` file containing the results of the Message Batch requests. Specified only once processing ends.

    Results in the file are not guaranteed to be in the same order as requests. Use the `custom_id` field to match results to requests.

### Errors

Any method can also return the general [HTTP errors](https://platform.claude.com/docs/en/api/errors?sdk=http).

Each code below is the value of `error.details.error_code` in the response body.

- `claude_code_key_creator_not_member` (HTTP status 400)

  The API key belongs to the Claude Code workspace, and the user who created it is no longer a member of the organization or of that workspace.

- `organization_on_hold` (HTTP status 400)

  Anthropic has disabled the organization for trust and safety reasons. An organization disabled for any other reason, such as billing, does not get this code. `appeal_url`, when present, is where the organization can appeal.

### Example

```bash
curl https://api.anthropic.com/v1/messages/batches/$MESSAGE_BATCH_ID/cancel \
    -X POST \
    -H 'Content-Length: 0' \
    -H 'anthropic-version: 2026-10-21' \
    -H "Authorization: Bearer $ANTHROPIC_API_KEY"
```

#### Response (200)

```json
{
  "id": "msgbatch_013Zva2CMHLNnXjNJJKqJ2EF",
  "archived_at": "2024-08-20T18:37:24.100435Z",
  "cancel_initiated_at": "2024-08-20T18:37:24.100435Z",
  "created_at": "2024-08-20T18:37:24.100435Z",
  "ended_at": "2024-08-20T18:37:24.100435Z",
  "expires_at": "2024-08-20T18:37:24.100435Z",
  "processing_status": "in_progress",
  "request_counts": {
    "canceled": 10,
    "errored": 30,
    "expired": 10,
    "processing": 100,
    "succeeded": 50
  },
  "results_url": "https://api.anthropic.com/v1/messages/batches/msgbatch_013Zva2CMHLNnXjNJJKqJ2EF/results",
  "type": "message_batch"
}
```

### Example (Claude Platform on AWS)

```bash
curl https://aws-external-anthropic.$AWS_REGION.api.aws/v1/messages/batches/$MESSAGE_BATCH_ID/cancel \
    -X POST \
    -H 'anthropic-version: 2026-10-21' \
    --aws-sigv4 "aws:amz:$AWS_REGION:aws-external-anthropic" \
    --user "$AWS_ACCESS_KEY_ID:$AWS_SECRET_ACCESS_KEY" \
    -H "x-amz-security-token: $AWS_SESSION_TOKEN" \
    -H "anthropic-workspace-id: $ANTHROPIC_AWS_WORKSPACE_ID"
```

### Example (Google Cloud, Anthropic managed)

```bash
curl https://claude.googleapis.com/v1/projects/$ANTHROPIC_GOOGLE_CLOUD_PROJECT/locations/global/workspaces/$ANTHROPIC_GOOGLE_CLOUD_WORKSPACE_ID/invoke/v1/messages/batches/$MESSAGE_BATCH_ID/cancel \
    -X POST \
    -H 'Content-Length: 0' \
    -H 'anthropic-version: 2026-10-21' \
    -H "Authorization: Bearer $(gcloud auth application-default print-access-token)"
```

## Delete a Message Batch

**DELETE** `/v1/messages/batches/{message_batch_id}`

Delete a Message Batch.

Message Batches can only be deleted once they've finished processing. If you'd like to delete an in-progress batch, you must first cancel it.

Learn more about the Message Batches API in our [user guide](https://platform.claude.com/docs/en/build-with-claude/batch-processing?sdk=http)

### Path parameters

- `message_batch_id: string`

  ID of the Message Batch.

### Headers

- `"anthropic-version": optional string`

  The version of the Claude API you want to use.

  Read more about versioning and our version history [here](https://platform.claude.com/docs/en/api/versioning?sdk=http).

- `"anthropic-workspace-id": optional string`

  Optional header to select the Workspace for this request. The value is a Workspace ID (for example, `wrkspc_011CZkZaBF1tNoB5wlCeusgy`).

  Only needed for credentials that can act on more than one Workspace. A credential that belongs to a specific Workspace may omit it; if sent, it must match that Workspace.

### Returns

- `DeletedMessageBatch object`

  - `type: "message_batch_deleted"`

    Deleted object type.

    For Message Batches, this is always `"message_batch_deleted"`.

    default: message_batch_deleted

  - `message_batch_id: string`

    ID of the Message Batch.

  - `id: string`

    **Deprecated**: Use `message_batch_id` instead; `id` always has the same value.

    ID of the Message Batch.

### Errors

Any method can also return the general [HTTP errors](https://platform.claude.com/docs/en/api/errors?sdk=http).

Each code below is the value of `error.details.error_code` in the response body.

- `claude_code_key_creator_not_member` (HTTP status 400)

  The API key belongs to the Claude Code workspace, and the user who created it is no longer a member of the organization or of that workspace.

- `organization_on_hold` (HTTP status 400)

  Anthropic has disabled the organization for trust and safety reasons. An organization disabled for any other reason, such as billing, does not get this code. `appeal_url`, when present, is where the organization can appeal.

### Example

```bash
curl https://api.anthropic.com/v1/messages/batches/$MESSAGE_BATCH_ID \
    -X DELETE \
    -H 'anthropic-version: 2026-10-21' \
    -H "Authorization: Bearer $ANTHROPIC_API_KEY"
```

#### Response (200)

```json
{
  "id": "msgbatch_013Zva2CMHLNnXjNJJKqJ2EF",
  "message_batch_id": "msgbatch_013Zva2CMHLNnXjNJJKqJ2EF",
  "type": "message_batch_deleted"
}
```

### Example (Claude Platform on AWS)

```bash
curl https://aws-external-anthropic.$AWS_REGION.api.aws/v1/messages/batches/$MESSAGE_BATCH_ID \
    -X DELETE \
    -H 'anthropic-version: 2026-10-21' \
    --aws-sigv4 "aws:amz:$AWS_REGION:aws-external-anthropic" \
    --user "$AWS_ACCESS_KEY_ID:$AWS_SECRET_ACCESS_KEY" \
    -H "x-amz-security-token: $AWS_SESSION_TOKEN" \
    -H "anthropic-workspace-id: $ANTHROPIC_AWS_WORKSPACE_ID"
```

### Example (Google Cloud, Anthropic managed)

```bash
curl https://claude.googleapis.com/v1/projects/$ANTHROPIC_GOOGLE_CLOUD_PROJECT/locations/global/workspaces/$ANTHROPIC_GOOGLE_CLOUD_WORKSPACE_ID/invoke/v1/messages/batches/$MESSAGE_BATCH_ID \
    -X DELETE \
    -H 'anthropic-version: 2026-10-21' \
    -H "Authorization: Bearer $(gcloud auth application-default print-access-token)"
```

## Retrieve Message Batch results

**GET** `/v1/messages/batches/{message_batch_id}/results`

Streams the results of a Message Batch as a `.jsonl` file.

Each line in the file is a JSON object containing the result of a single request in the Message Batch. Results are not guaranteed to be in the same order as requests. Use the `custom_id` field to match results to requests.

Learn more about the Message Batches API in our [user guide](https://platform.claude.com/docs/en/build-with-claude/batch-processing?sdk=http)

### Path parameters

- `message_batch_id: string`

  ID of the Message Batch.

### Headers

- `"anthropic-version": optional string`

  The version of the Claude API you want to use.

  Read more about versioning and our version history [here](https://platform.claude.com/docs/en/api/versioning?sdk=http).

- `"anthropic-workspace-id": optional string`

  Optional header to select the Workspace for this request. The value is a Workspace ID (for example, `wrkspc_011CZkZaBF1tNoB5wlCeusgy`).

  Only needed for credentials that can act on more than one Workspace. A credential that belongs to a specific Workspace may omit it; if sent, it must match that Workspace.

### Returns

- `MessageBatchIndividualResponse object`

  This is a single line in the response `.jsonl` file and does not represent the response as a whole.

  - `custom_id: string`

    Developer-provided ID created for each request in a Message Batch. Useful for matching results to requests, as results may be given out of request order.

    Must be unique for each request within the Message Batch.

  - `result: MessageBatchResult`

    Processing result for this request.

    Contains a Message output if processing was successful, an error response if processing failed, or the reason why processing was not attempted, such as cancellation or expiration.

    - `MessageBatchSucceededResult object`

      - `type: "succeeded"`

        default: succeeded

      - `message: Message`

        - `type: "message"`

          Object type.

          For Messages, this is always `"message"`.

          default: message

        - `id: string`

          Unique object identifier.

          The format and length of IDs may change over time.

        - `container: Container or null`

          Information about the container used in this request.

          This will be non-null if a container tool (e.g. code execution) was used.

          - `id: string`

            Identifier for the container used in this request

          - `expires_at: string`

            The time at which the container will expire.

            format: date-time

          - `skills: array of ContainerSkill or null`

            Skills loaded in the container

            - `type: "anthropic" or "custom"`

              Type of skill - either 'anthropic' (built-in) or 'custom' (user-defined)

              - `"anthropic"`

              - `"custom"`

            - `skill_id: string`

              Skill ID

              minLength: 1, maxLength: 64

            - `version: string`

              The resolved version: a skill version ID for custom skills.

              minLength: 1, maxLength: 64

        - `content: array of ContentBlock`

          Content generated by the model.

          This is an array of content blocks, each of which has a `type` that determines its shape.

          Example:

          ```json
          [{"type": "text", "text": "Hi, I'm Claude."}]
          ```

          If the request input `messages` ended with an `assistant` turn, then the response `content` will continue directly from that last turn. You can use this to constrain the model's output.

          For example, if the input `messages` were:

          ```json
          [
            {"role": "user", "content": "What's the Greek name for Sun? (A) Sol (B) Helios (C) Sun"},
            {"role": "assistant", "content": "The best answer is ("}
          ]
          ```

          Then the response `content` might be:

          ```json
          [{"type": "text", "text": "B)"}]
          ```

          - `TextBlock object`

            - `type: "text"`

              default: text

            - `citations: array of TextCitation or null`

              Citations supporting the text block.

              The type of citation returned will depend on the type of document being cited. Citing a PDF results in `page_location`, plain text results in `char_location`, and content document results in `content_block_location`.

              - `CitationCharLocation object`

                - `type: "char_location"`

                  default: char_location

                - `cited_text: string`

                - `document_index: number`

                  minimum: 0

                - `document_title: string or null`

                - `end_char_index: number`

                - `file_id: string or null`

                - `start_char_index: number`

                  minimum: 0

              - `CitationPageLocation object`

                - `type: "page_location"`

                  default: page_location

                - `cited_text: string`

                - `document_index: number`

                  minimum: 0

                - `document_title: string or null`

                - `end_page_number: number`

                - `file_id: string or null`

                - `start_page_number: number`

                  minimum: 1

              - `CitationContentBlockLocation object`

                - `type: "content_block_location"`

                  default: content_block_location

                - `cited_text: string`

                  The full text of the cited block range, concatenated.

                  Always equals the contents of `content[start_block_index:end_block_index]` joined together. The text block is the minimal citable unit; this field is never a substring of a single block. Not counted toward output tokens, and not counted toward input tokens when sent back in subsequent turns.

                - `document_index: number`

                  minimum: 0

                - `document_title: string or null`

                - `end_block_index: number`

                  Exclusive 0-based end index of the cited block range in the source's `content` array.

                  Always greater than `start_block_index`; a single-block citation has `end_block_index = start_block_index + 1`.

                - `file_id: string or null`

                - `start_block_index: number`

                  0-based index of the first cited block in the source's `content` array.

                  minimum: 0

              - `CitationsWebSearchResultLocation object`

                - `type: "web_search_result_location"`

                  default: web_search_result_location

                - `cited_text: string`

                - `encrypted_index: string`

                - `title: string or null`

                  maxLength: 512

                - `url: string`

              - `CitationsSearchResultLocation object`

                - `type: "search_result_location"`

                  default: search_result_location

                - `cited_text: string`

                  The full text of the cited block range, concatenated.

                  Always equals the contents of `content[start_block_index:end_block_index]` joined together. The text block is the minimal citable unit; this field is never a substring of a single block. Not counted toward output tokens, and not counted toward input tokens when sent back in subsequent turns.

                - `end_block_index: number`

                  Exclusive 0-based end index of the cited block range in the source's `content` array.

                  Always greater than `start_block_index`; a single-block citation has `end_block_index = start_block_index + 1`.

                - `search_result_index: number`

                  0-based index of the cited search result among all `search_result` content blocks in the request, in the order they appear across messages and tool results.

                  Counted separately from `document_index`; server-side web search results are not included in this count.

                  minimum: 0

                - `source: string`

                - `start_block_index: number`

                  0-based index of the first cited block in the source's `content` array.

                  minimum: 0

                - `title: string or null`

            - `text: string`

          - `ThinkingBlock object`

            - `type: "thinking"`

              default: thinking

            - `signature: string`

              A value used to verify that this thinking block was generated by Claude when it is passed back to the API.

              This is an opaque field and should not be interpreted or parsed. When passing thinking blocks back to the API (required when using tools with extended thinking), pass them back exactly as received, with this field intact.

              See [extended thinking](https://platform.claude.com/docs/en/build-with-claude/extended-thinking?sdk=http) for details.

            - `thinking: string`

              The text of Claude's thinking process for this block.

          - `RedactedThinkingBlock object`

            - `type: "redacted_thinking"`

              default: redacted_thinking

            - `data: string`

              The contents of this redacted thinking block, returned when portions of the model's thinking were safety-redacted. This field is opaque and encrypted, with no readable content.

              Pass `redacted_thinking` blocks back to the API unchanged when continuing a multi-turn conversation.

              See [extended thinking](https://platform.claude.com/docs/en/build-with-claude/extended-thinking?sdk=http#redacted-thinking-blocks) for details.

          - `ToolUseBlock object`

            - `type: "tool_use"`

              default: tool_use

            - `id: string`

              pattern: ^[a-zA-Z0-9_-]+$

            - `caller: DirectCaller or ServerToolCaller or ServerToolCaller20260120`

              default: {"type":"direct"}

              - `DirectCaller object`

                Tool invocation directly from the model.

                - `type: "direct"`

              - `ServerToolCaller object`

                Tool invocation generated by a server-side tool.

                - `type: "code_execution_20250825"`

                - `tool_id: string`

                  pattern: ^srvtoolu_[a-zA-Z0-9_]+$

              - `ServerToolCaller20260120 object`

                - `type: "code_execution_20260120"`

                - `tool_id: string`

                  pattern: ^srvtoolu_[a-zA-Z0-9_]+$

            - `input: map[unknown]`

            - `name: string`

              minLength: 1

            - `toolset_name: optional string or null`

              For a toolset member tool_use, the toolset family.

              minLength: 1, maxLength: 64, pattern: ^[a-zA-Z0-9_-]+$

          - `ServerToolUseBlock object`

            - `type: "server_tool_use"`

              default: server_tool_use

            - `id: string`

              pattern: ^srvtoolu_[a-zA-Z0-9_]+$

            - `caller: DirectCaller or ServerToolCaller or ServerToolCaller20260120`

              default: {"type":"direct"}

              - `DirectCaller object`

                Tool invocation directly from the model.

              - `ServerToolCaller object`

                Tool invocation generated by a server-side tool.

              - `ServerToolCaller20260120 object`

            - `input: map[unknown]`

            - `name: "web_search" or "web_fetch" or "code_execution" or 4 more`

              - `"web_search"`

              - `"web_fetch"`

              - `"code_execution"`

              - `"bash_code_execution"`

              - `"text_editor_code_execution"`

              - `"tool_search_tool_regex"`

              - `"tool_search_tool_bm25"`

          - `WebSearchToolResultBlock object`

            - `type: "web_search_tool_result"`

              default: web_search_tool_result

            - `caller: DirectCaller or ServerToolCaller or ServerToolCaller20260120`

              default: {"type":"direct"}

              - `DirectCaller object`

                Tool invocation directly from the model.

              - `ServerToolCaller object`

                Tool invocation generated by a server-side tool.

              - `ServerToolCaller20260120 object`

            - `content: WebSearchToolResultBlockContent`

              - `WebSearchToolResultErrorObject object`

                - `type: "web_search_tool_result_error"`

                  default: web_search_tool_result_error

                - `error_code: WebSearchToolResultErrorCode`

                  - `"invalid_tool_input"`

                  - `"unavailable"`

                  - `"max_uses_exceeded"`

                  - `"too_many_requests"`

                  - `"query_too_long"`

                  - `"request_too_large"`

              - `array of WebSearchResultBlock`

                - `type: "web_search_result"`

                  default: web_search_result

                - `encrypted_content: string`

                - `page_age: string or null`

                - `title: string`

                - `url: string`

            - `tool_use_id: string`

              pattern: ^srvtoolu_[a-zA-Z0-9_]+$

          - `WebFetchToolResultBlock object`

            - `type: "web_fetch_tool_result"`

              default: web_fetch_tool_result

            - `caller: DirectCaller or ServerToolCaller or ServerToolCaller20260120`

              default: {"type":"direct"}

              - `DirectCaller object`

                Tool invocation directly from the model.

              - `ServerToolCaller object`

                Tool invocation generated by a server-side tool.

              - `ServerToolCaller20260120 object`

            - `content: WebFetchToolResultErrorBlock or WebFetchBlock`

              - `WebFetchToolResultErrorBlock object`

                - `type: "web_fetch_tool_result_error"`

                  default: web_fetch_tool_result_error

                - `error_code: WebFetchToolResultErrorCode`

                  - `"invalid_tool_input"`

                  - `"url_too_long"`

                  - `"url_not_allowed"`

                  - `"url_not_in_prior_context"`

                  - `"url_not_accessible"`

                  - `"unsupported_content_type"`

                  - `"too_many_requests"`

                  - `"max_uses_exceeded"`

                  - `"unavailable"`

                  - `"content_too_large"`

              - `WebFetchBlock object`

                - `type: "web_fetch_result"`

                  default: web_fetch_result

                - `content: DocumentBlock`

                  - `type: "document"`

                    default: document

                  - `citations: CitationsConfig or null`

                    Citation configuration for the document

                    - `enabled: boolean`

                      default: false

                  - `source: Base64PDFSource or PlainTextSource`

                    - `Base64PDFSource object`

                      - `type: "base64"`

                      - `data: string`

                        format: byte

                      - `media_type: "application/pdf"`

                    - `PlainTextSource object`

                      - `type: "text"`

                      - `data: string`

                      - `media_type: "text/plain"`

                  - `title: string or null`

                    The title of the document

                - `retrieved_at: string or null`

                  ISO 8601 timestamp when the content was retrieved

                - `url: string`

                  Fetched content URL

            - `tool_use_id: string`

              pattern: ^srvtoolu_[a-zA-Z0-9_]+$

          - `CodeExecutionToolResultBlock object`

            - `type: "code_execution_tool_result"`

              default: code_execution_tool_result

            - `content: CodeExecutionToolResultBlockContent`

              - `CodeExecutionToolResultErrorObject object`

                - `type: "code_execution_tool_result_error"`

                  default: code_execution_tool_result_error

                - `error_code: CodeExecutionToolResultErrorCode`

                  - `"invalid_tool_input"`

                  - `"unavailable"`

                  - `"too_many_requests"`

                  - `"execution_time_exceeded"`

              - `CodeExecutionResultBlock object`

                - `type: "code_execution_result"`

                  default: code_execution_result

                - `content: array of CodeExecutionOutputBlock`

                  - `type: "code_execution_output"`

                    default: code_execution_output

                  - `file_id: string`

                - `return_code: number`

                - `stderr: string`

                - `stdout: string`

              - `EncryptedCodeExecutionResultBlock object`

                The output and exit code of Python code that Claude ran with the code execution tool, with standard output in encrypted form.

                The API returns this block in place of `code_execution_result` when the code called the web search tool.

                See the [programmatic tool calling guide](https://platform.claude.com/docs/en/agents-and-tools/tool-use/programmatic-tool-calling?sdk=http) to learn more about programmatic tool calling.

                - `type: "encrypted_code_execution_result"`

                  default: encrypted_code_execution_result

                - `content: array of CodeExecutionOutputBlock`

                  - `type: "code_execution_output"`

                    default: code_execution_output

                  - `file_id: string`

                - `encrypted_stdout: string`

                - `return_code: number`

                - `stderr: string`

            - `tool_use_id: string`

              pattern: ^srvtoolu_[a-zA-Z0-9_]+$

          - `BashCodeExecutionToolResultBlock object`

            - `type: "bash_code_execution_tool_result"`

              default: bash_code_execution_tool_result

            - `content: BashCodeExecutionToolResultErrorObject or BashCodeExecutionResultBlock`

              - `BashCodeExecutionToolResultErrorObject object`

                - `type: "bash_code_execution_tool_result_error"`

                  default: bash_code_execution_tool_result_error

                - `error_code: BashCodeExecutionToolResultErrorCode`

                  - `"invalid_tool_input"`

                  - `"unavailable"`

                  - `"too_many_requests"`

                  - `"execution_time_exceeded"`

                  - `"output_file_too_large"`

              - `BashCodeExecutionResultBlock object`

                - `type: "bash_code_execution_result"`

                  default: bash_code_execution_result

                - `content: array of BashCodeExecutionOutputBlock`

                  - `type: "bash_code_execution_output"`

                    default: bash_code_execution_output

                  - `file_id: string`

                - `return_code: number`

                - `stderr: string`

                - `stdout: string`

            - `tool_use_id: string`

              pattern: ^srvtoolu_[a-zA-Z0-9_]+$

          - `TextEditorCodeExecutionToolResultBlock object`

            - `type: "text_editor_code_execution_tool_result"`

              default: text_editor_code_execution_tool_result

            - `content: TextEditorCodeExecutionToolResultErrorObject or TextEditorCodeExecutionViewResultBlock or TextEditorCodeExecutionCreateResultBlock or TextEditorCodeExecutionStrReplaceResultBlock`

              - `TextEditorCodeExecutionToolResultErrorObject object`

                - `type: "text_editor_code_execution_tool_result_error"`

                  default: text_editor_code_execution_tool_result_error

                - `error_code: TextEditorCodeExecutionToolResultErrorCode`

                  - `"invalid_tool_input"`

                  - `"unavailable"`

                  - `"too_many_requests"`

                  - `"execution_time_exceeded"`

                  - `"file_not_found"`

                - `error_message: string or null`

              - `TextEditorCodeExecutionViewResultBlock object`

                - `type: "text_editor_code_execution_view_result"`

                  default: text_editor_code_execution_view_result

                - `content: string`

                - `file_type: "text" or "image" or "pdf"`

                  - `"text"`

                  - `"image"`

                  - `"pdf"`

                - `num_lines: number or null`

                - `start_line: number or null`

                - `total_lines: number or null`

              - `TextEditorCodeExecutionCreateResultBlock object`

                - `type: "text_editor_code_execution_create_result"`

                  default: text_editor_code_execution_create_result

                - `is_file_update: boolean`

              - `TextEditorCodeExecutionStrReplaceResultBlock object`

                - `type: "text_editor_code_execution_str_replace_result"`

                  default: text_editor_code_execution_str_replace_result

                - `lines: array of string or null`

                - `new_lines: number or null`

                - `new_start: number or null`

                - `old_lines: number or null`

                - `old_start: number or null`

            - `tool_use_id: string`

              pattern: ^srvtoolu_[a-zA-Z0-9_]+$

          - `ToolSearchToolResultBlock object`

            - `type: "tool_search_tool_result"`

              default: tool_search_tool_result

            - `content: ToolSearchToolResultErrorObject or ToolSearchToolSearchResultBlock`

              - `ToolSearchToolResultErrorObject object`

                - `type: "tool_search_tool_result_error"`

                  default: tool_search_tool_result_error

                - `error_code: ToolSearchToolResultErrorCode`

                  - `"invalid_tool_input"`

                  - `"unavailable"`

                  - `"too_many_requests"`

                  - `"execution_time_exceeded"`

                - `error_message: string or null`

              - `ToolSearchToolSearchResultBlock object`

                - `type: "tool_search_tool_search_result"`

                  default: tool_search_tool_search_result

                - `tool_references: array of ToolReferenceBlock`

                  - `type: "tool_reference"`

                    default: tool_reference

                  - `tool_name: string`

                    minLength: 1, maxLength: 256, pattern: ^[a-zA-Z0-9_-]{1,256}$

            - `tool_use_id: string`

              pattern: ^srvtoolu_[a-zA-Z0-9_]+$

          - `ContainerUploadBlock object`

            Response model for a file uploaded to the container.

            - `type: "container_upload"`

              default: container_upload

            - `file_id: string`

        - `diagnostics: Diagnostics or null`

          Request-level diagnostics. `null` when the request did not supply `diagnostics`, or when it did and no prompt-cache divergence was detected.

          - `cache_miss_reason: CacheMissReason or null`

            Explains why the prompt cache could not fully reuse the prefix from the request identified by `diagnostics.previous_message_id`. `null` means diagnosis is still pending — the response was serialized before the background comparison completed.

            - `CacheMissModelChanged object`

              A `cache_miss_reason` for a request whose `model` or `speed` differs from the previous request's.

              See the [cache diagnostics guide](https://platform.claude.com/docs/en/build-with-claude/cache-diagnostics?sdk=http#cache-miss-reason-types) to learn what to change for each reason.

              - `type: "model_changed"`

                default: model_changed

              - `cache_missed_input_tokens: number`

                Approximate number of input tokens that would have been read from cache had the prefix matched the previous request.

            - `CacheMissSystemChanged object`

              A `cache_miss_reason` for a request whose `system` differs from the previous request's.

              See the [cache diagnostics guide](https://platform.claude.com/docs/en/build-with-claude/cache-diagnostics?sdk=http#cache-miss-reason-types) to learn what to change for each reason.

              - `type: "system_changed"`

                default: system_changed

              - `cache_missed_input_tokens: number`

                Approximate number of input tokens that would have been read from cache had the prefix matched the previous request.

            - `CacheMissToolsChanged object`

              A `cache_miss_reason` for a request whose `tools` differ from the previous request's, for example because tools were added, removed, or reordered.

              See the [cache diagnostics guide](https://platform.claude.com/docs/en/build-with-claude/cache-diagnostics?sdk=http#cache-miss-reason-types) to learn what to change for each reason.

              - `type: "tools_changed"`

                default: tools_changed

              - `cache_missed_input_tokens: number`

                Approximate number of input tokens that would have been read from cache had the prefix matched the previous request.

            - `CacheMissMessagesChanged object`

              A `cache_miss_reason` for a request whose `messages` differ from the previous request's in an earlier entry, instead of only having entries appended. The `model`, `system`, and `tools` match.

              See the [cache diagnostics guide](https://platform.claude.com/docs/en/build-with-claude/cache-diagnostics?sdk=http#cache-miss-reason-types) to learn what to change for each reason.

              - `type: "messages_changed"`

                default: messages_changed

              - `cache_missed_input_tokens: number`

                Approximate number of input tokens that would have been read from cache had the prefix matched the previous request.

            - `CacheMissPreviousMessageNotFound object`

              A `cache_miss_reason` for when the API doesn't have a stored record of the request that `diagnostics.previous_message_id` references.

              This doesn't mean that this request changed.

              See the [cache diagnostics guide](https://platform.claude.com/docs/en/build-with-claude/cache-diagnostics?sdk=http#cache-miss-reason-types) to learn what to change for each reason.

              - `type: "previous_message_not_found"`

                default: previous_message_not_found

            - `CacheMissUnavailable object`

              A `cache_miss_reason` for when the API can't give a diagnosis. The request itself was processed normally.

              This includes a request whose `model`, `system`, and `tools` match the previous request's but whose other prompt-affecting parameters, such as `thinking` or `tool_choice`, differ.

              See the [cache diagnostics guide](https://platform.claude.com/docs/en/build-with-claude/cache-diagnostics?sdk=http#cache-miss-reason-types) to learn what to change for each reason.

              - `type: "unavailable"`

                default: unavailable

        - `model: Model`

          The model that will complete your prompt.

          See [models](https://docs.anthropic.com/en/docs/models-overview) for additional details and options.

          - `"claude-opus-5-6"`

            Powerful intelligence for coding, knowledge work, and long-running agents

          - `"claude-sonnet-5-6"`

            Efficient model for coding and agents

          - `"claude-fable-5-2"`

            Built for the most ambitious work in coding, enterprise workflows, and the sciences

          - `"claude-mythos-5-2"`

            Built for the most demanding cybersecurity and life sciences research, available through verification programs

          - `"claude-haiku-5-5"`

            Fastest model for high-volume, real-time tasks

          - `"claude-sonnet-5-5"`

            Efficient model for coding and agents

          - `"claude-fable-5-1"`

            Frontier intelligence for ambitious tasks across coding, scientific discovery, and enterprise workflows

          - `"claude-opus-5-5"`

            Powerful intelligence for coding, knowledge work, and long-running agents

          - `"claude-mythos-5-1"`

            Our most capable model for cybersecurity and biology research, available through trusted access programs

          - `"claude-sonnet-5"`

            Efficient model for coding and agents

          - `"claude-fable-5"`

            Next generation of intelligence for the hardest knowledge work and coding problems

          - `"claude-mythos-5"`

            Most capable model for cybersecurity and biology research

          - `"claude-opus-5"`

            Powerful intelligence for long-running agents and coding

          - `"claude-opus-4-8"`

            Powerful intelligence for long-running agents and coding

          - `"claude-opus-4-7"`

            Powerful intelligence for long-running agents and coding

          - `"claude-opus-4-6"`

            Powerful intelligence for long-running agents and coding

          - `"claude-sonnet-4-6"`

            Best combination of speed and intelligence

          - `"claude-haiku-4-5"`

          - `"claude-haiku-4-5-20251001"`

          - `"claude-opus-4-5"`

            **Deprecated**: Will reach end-of-life on January 22, 2027. Please migrate to claude-opus-5-5. Visit https://docs.anthropic.com/en/docs/resources/model-deprecations for more information.

            Powerful intelligence for long-running agents and coding

          - `"claude-opus-4-5-20251101"`

            **Deprecated**: Will reach end-of-life on January 22, 2027. Please migrate to claude-opus-5-5. Visit https://docs.anthropic.com/en/docs/resources/model-deprecations for more information.

            Powerful intelligence for long-running agents and coding

          - `string`

        - `role: "assistant"`

          Conversational role of the generated message.

          This will always be `"assistant"`.

          default: assistant

        - `stop_details: RefusalStopDetails or null`

          Structured information about why model output stopped.

          This is `null` when the `stop_reason` has no additional detail to report.

          - `type: "refusal"`

            default: refusal

          - `category: "cyber" or "bio" or "frontier_llm" or 3 more or null`

            The policy category that triggered the refusal.

            `null` when the refusal doesn't map to a named category.

            - `"cyber"`

              The request could enable cyber harm, such as malware or exploit development. Benign cybersecurity work can also trigger this category.

            - `"bio"`

              The request could enable biological harm, such as dangerous lab methods. Beneficial life sciences work can also trigger this category.

            - `"frontier_llm"`

              The request may involve work that could speed up frontier AI development. Adjacent AI research work can also trigger this category.

            - `"reasoning_extraction"`

              The request asks the model to reproduce its internal reasoning in the response text. To get reasoning in a structured form instead, use [adaptive thinking](https://platform.claude.com/docs/en/build-with-claude/adaptive-thinking?sdk=http).

            - `"general_harms"`

              The request could be related to an area that was determined as harmful. Benign work might sometimes trigger this category.

            - `"cryptanalysis"`

              The request could help with research aimed at breaking widely used cryptography deployed in real-world systems, including legacy or deprecated schemes, or at solving the math problems that this cryptography relies on. Benign math and cybersecurity work can also trigger this category.

          - `explanation: string or null`

            Human-readable explanation of the refusal.

            This text is not guaranteed to be stable. `null` when no explanation is available for the category.

        - `stop_reason: StopReason or null`

          The reason the response stopped.

          Possible values:

          * `"end_turn"`: The model reached a natural stopping point.
          * `"max_tokens"`: The response reached your `max_tokens` limit or the model's maximum.
          * `"stop_sequence"`: The model generated one of your `stop_sequences`.
          * `"tool_use"`: The model called one or more tools.
          * `"pause_turn"`: The API paused a long-running turn. To continue, send the response back as-is in another request.
          * `"refusal"`: Streaming classifiers intervened to handle a possible policy violation.
          * `"model_context_window_exceeded"`: The model reached its context window limit.
          * `"schema_enforcement_failed"`: The model's output didn't match the schema of your output format or strict tool. Discard the response, and don't run its tool calls.

          This value is null only in the `message_start` event of a streaming response.

          - `"end_turn"`

          - `"max_tokens"`

          - `"stop_sequence"`

          - `"tool_use"`

          - `"pause_turn"`

          - `"refusal"`

          - `"model_context_window_exceeded"`

          - `"schema_enforcement_failed"`

        - `stop_sequence: string or null`

          Which custom stop sequence was generated, if any.

          This value will be a non-null string if one of your custom stop sequences was generated.

        - `usage: Usage`

          Billing and rate-limit usage.

          Anthropic's API bills and rate-limits by token counts, as tokens represent the underlying cost to our systems.

          Under the hood, the API transforms requests into a format suitable for the model. The model's output then goes through a parsing stage before becoming an API response. As a result, the token counts in `usage` will not match one-to-one with the exact visible content of an API request or response.

          For example, `output_tokens` will be non-zero, even for an empty string response from Claude.

          Total input tokens in a request is the summation of `input_tokens`, `cache_creation_input_tokens`, and `cache_read_input_tokens`.

          - `cache_creation: CacheCreation or null`

            Breakdown of cached tokens by TTL

            - `ephemeral_1h_input_tokens: number`

              The number of input tokens used to create the 1 hour cache entry.

              default: 0, minimum: 0

            - `ephemeral_5m_input_tokens: number`

              The number of input tokens used to create the 5 minute cache entry.

              default: 0, minimum: 0

          - `cache_creation_input_tokens: number or null`

            The number of input tokens used to create the cache entry.

            minimum: 0

          - `cache_read_input_tokens: number or null`

            The number of input tokens read from the cache.

            minimum: 0

          - `inference_geo: string or null`

            The geographic region where inference was performed for this request.

          - `input_tokens: number`

            The number of input tokens which were used.

            minimum: 0

          - `output_tokens: number`

            The number of output tokens which were used.

            minimum: 0

          - `output_tokens_details: OutputTokensDetails or null`

            Breakdown of output tokens by category.

            `output_tokens` remains the inclusive, authoritative total used for billing.
            This object provides a read-only decomposition for observability — for example,
            how many of the billed output tokens were spent on internal reasoning that may
            have been summarized before being returned to you.

            - `thinking_tokens: number`

              Number of output tokens the model generated as internal reasoning, including
              the thinking-block delimiter tokens.

              Reflects the raw reasoning the model produced, not the (possibly shorter)
              summarized thinking text returned in the response body. It may differ from the model's exact
              generation count by a small number of tokens. Always ≤ `output_tokens`;
              `output_tokens - thinking_tokens` approximates the non-reasoning output.

              default: 0, minimum: 0

          - `server_tool_use: ServerToolUsage or null`

            The number of server tool requests.

            - `web_fetch_requests: number`

              The number of web fetch tool requests.

              default: 0, minimum: 0

            - `web_search_requests: number`

              The number of web search tool requests.

              default: 0, minimum: 0

          - `service_tier: "standard" or "priority" or "batch" or null`

            If the request used the priority, standard, or batch tier.

            - `"standard"`

            - `"priority"`

            - `"batch"`

          - `speed: "standard" or "fast" or null`

            The inference speed mode used for this request.

            - `"standard"`

            - `"fast"`

    - `MessageBatchErroredResult object`

      - `type: "errored"`

        default: errored

      - `error: ErrorResponse`

        - `type: "error"`

          default: error

        - `error: ErrorObject`

          - `InvalidRequestErrorObject object`

            - `type: "invalid_request_error"`

              The broad category of the error.

              default: invalid_request_error

            - `message: string`

              A human-readable explanation of the error. Its wording can change, so don't match on it.

              default: Invalid request

          - `AuthenticationErrorObject object`

            - `type: "authentication_error"`

              The broad category of the error.

              default: authentication_error

            - `message: string`

              A human-readable explanation of the error. Its wording can change, so don't match on it.

              default: Authentication error

          - `BillingErrorObject object`

            - `type: "billing_error"`

              The broad category of the error.

              default: billing_error

            - `message: string`

              A human-readable explanation of the error. Its wording can change, so don't match on it.

              default: Billing error

          - `PermissionErrorObject object`

            - `type: "permission_error"`

              The broad category of the error.

              default: permission_error

            - `message: string`

              A human-readable explanation of the error. Its wording can change, so don't match on it.

              default: Permission denied

          - `NotFoundErrorObject object`

            - `type: "not_found_error"`

              The broad category of the error.

              default: not_found_error

            - `message: string`

              A human-readable explanation of the error. Its wording can change, so don't match on it.

              default: Not found

          - `RateLimitErrorObject object`

            - `type: "rate_limit_error"`

              The broad category of the error.

              default: rate_limit_error

            - `message: string`

              A human-readable explanation of the error. Its wording can change, so don't match on it.

              default: Rate limited

          - `GatewayTimeoutErrorObject object`

            - `type: "timeout_error"`

              The broad category of the error.

              default: timeout_error

            - `message: string`

              A human-readable explanation of the error. Its wording can change, so don't match on it.

              default: Request timeout

          - `APIErrorObject object`

            - `type: "api_error"`

              The broad category of the error.

              default: api_error

            - `message: string`

              A human-readable explanation of the error. Its wording can change, so don't match on it.

              default: Internal server error

          - `OverloadedErrorObject object`

            - `type: "overloaded_error"`

              The broad category of the error.

              default: overloaded_error

            - `message: string`

              A human-readable explanation of the error. Its wording can change, so don't match on it.

              default: Overloaded

        - `request_id: string or null`

    - `MessageBatchCanceledResult object`

      - `type: "canceled"`

        default: canceled

    - `MessageBatchExpiredResult object`

      - `type: "expired"`

        default: expired

### Errors

Any method can also return the general [HTTP errors](https://platform.claude.com/docs/en/api/errors?sdk=http).

Each code below is the value of `error.details.error_code` in the response body.

- `claude_code_key_creator_not_member` (HTTP status 400)

  The API key belongs to the Claude Code workspace, and the user who created it is no longer a member of the organization or of that workspace.

- `cmek_key_disabled` (HTTP status 400)

  The workspace's customer-managed encryption key is disabled or revoked. Re-enable the key, then retry.

- `organization_on_hold` (HTTP status 400)

  Anthropic has disabled the organization for trust and safety reasons. An organization disabled for any other reason, such as billing, does not get this code. `appeal_url`, when present, is where the organization can appeal.

### Example

```bash
curl https://api.anthropic.com/v1/messages/batches/$MESSAGE_BATCH_ID/results \
    -H 'anthropic-version: 2026-10-21' \
    -H "Authorization: Bearer $ANTHROPIC_API_KEY"
```

### Example (Claude Platform on AWS)

```bash
curl https://aws-external-anthropic.$AWS_REGION.api.aws/v1/messages/batches/$MESSAGE_BATCH_ID/results \
    -H 'anthropic-version: 2026-10-21' \
    --aws-sigv4 "aws:amz:$AWS_REGION:aws-external-anthropic" \
    --user "$AWS_ACCESS_KEY_ID:$AWS_SECRET_ACCESS_KEY" \
    -H "x-amz-security-token: $AWS_SESSION_TOKEN" \
    -H "anthropic-workspace-id: $ANTHROPIC_AWS_WORKSPACE_ID"
```

### Example (Google Cloud, Anthropic managed)

```bash
curl https://claude.googleapis.com/v1/projects/$ANTHROPIC_GOOGLE_CLOUD_PROJECT/locations/global/workspaces/$ANTHROPIC_GOOGLE_CLOUD_WORKSPACE_ID/invoke/v1/messages/batches/$MESSAGE_BATCH_ID/results \
    -H 'anthropic-version: 2026-10-21' \
    -H "Authorization: Bearer $(gcloud auth application-default print-access-token)"
```

## Domain types

### Deleted Message Batch

- `DeletedMessageBatch object`

  - `type: "message_batch_deleted"`

    Deleted object type.

    For Message Batches, this is always `"message_batch_deleted"`.

    default: message_batch_deleted

  - `message_batch_id: string`

    ID of the Message Batch.

  - `id: string`

    **Deprecated**: Use `message_batch_id` instead; `id` always has the same value.

    ID of the Message Batch.

### Message Batch

- `MessageBatch object`

  - `type: "message_batch"`

    Object type.

    For Message Batches, this is always `"message_batch"`.

    default: message_batch

  - `id: string`

    Unique object identifier.

    The format and length of IDs may change over time.

  - `archived_at: string or null`

    RFC 3339 datetime string representing the time at which the Message Batch was archived and its results became unavailable.

    format: date-time

  - `cancel_initiated_at: string or null`

    RFC 3339 datetime string representing the time at which cancellation was initiated for the Message Batch. Specified only if cancellation was initiated.

    format: date-time

  - `created_at: string`

    RFC 3339 datetime string representing the time at which the Message Batch was created.

    format: date-time

  - `ended_at: string or null`

    RFC 3339 datetime string representing the time at which processing for the Message Batch ended. Specified only once processing ends.

    Processing ends when every request in a Message Batch has either succeeded, errored, canceled, or expired.

    format: date-time

  - `expires_at: string`

    RFC 3339 datetime string representing the time at which the Message Batch will expire and end processing, which is 24 hours after creation.

    format: date-time

  - `processing_status: "in_progress" or "canceling" or "ended"`

    Processing status of the Message Batch.

    - `"in_progress"`

    - `"canceling"`

    - `"ended"`

  - `request_counts: MessageBatchRequestCounts`

    Tallies requests within the Message Batch, categorized by their status.

    Requests start as `processing` and move to one of the other statuses only once processing of the entire batch ends. The sum of all values always matches the total number of requests in the batch.

    - `canceled: number`

      Number of requests in the Message Batch that have been canceled.

      This is zero until processing of the entire Message Batch has ended.

      default: 0

    - `errored: number`

      Number of requests in the Message Batch that encountered an error.

      This is zero until processing of the entire Message Batch has ended.

      default: 0

    - `expired: number`

      Number of requests in the Message Batch that have expired.

      This is zero until processing of the entire Message Batch has ended.

      default: 0

    - `processing: number`

      Number of requests in the Message Batch that are processing.

      default: 0

    - `succeeded: number`

      Number of requests in the Message Batch that have completed successfully.

      This is zero until processing of the entire Message Batch has ended.

      default: 0

  - `results_url: string or null`

    URL to a `.jsonl` file containing the results of the Message Batch requests. Specified only once processing ends.

    Results in the file are not guaranteed to be in the same order as requests. Use the `custom_id` field to match results to requests.

### Message Batch Canceled Result

- `MessageBatchCanceledResult object`

  - `type: "canceled"`

    default: canceled

### Message Batch Errored Result

- `MessageBatchErroredResult object`

  - `type: "errored"`

    default: errored

  - `error: ErrorResponse`

    - `type: "error"`

      default: error

    - `error: ErrorObject`

      - `InvalidRequestErrorObject object`

        - `type: "invalid_request_error"`

          The broad category of the error.

          default: invalid_request_error

        - `message: string`

          A human-readable explanation of the error. Its wording can change, so don't match on it.

          default: Invalid request

      - `AuthenticationErrorObject object`

        - `type: "authentication_error"`

          The broad category of the error.

          default: authentication_error

        - `message: string`

          A human-readable explanation of the error. Its wording can change, so don't match on it.

          default: Authentication error

      - `BillingErrorObject object`

        - `type: "billing_error"`

          The broad category of the error.

          default: billing_error

        - `message: string`

          A human-readable explanation of the error. Its wording can change, so don't match on it.

          default: Billing error

      - `PermissionErrorObject object`

        - `type: "permission_error"`

          The broad category of the error.

          default: permission_error

        - `message: string`

          A human-readable explanation of the error. Its wording can change, so don't match on it.

          default: Permission denied

      - `NotFoundErrorObject object`

        - `type: "not_found_error"`

          The broad category of the error.

          default: not_found_error

        - `message: string`

          A human-readable explanation of the error. Its wording can change, so don't match on it.

          default: Not found

      - `RateLimitErrorObject object`

        - `type: "rate_limit_error"`

          The broad category of the error.

          default: rate_limit_error

        - `message: string`

          A human-readable explanation of the error. Its wording can change, so don't match on it.

          default: Rate limited

      - `GatewayTimeoutErrorObject object`

        - `type: "timeout_error"`

          The broad category of the error.

          default: timeout_error

        - `message: string`

          A human-readable explanation of the error. Its wording can change, so don't match on it.

          default: Request timeout

      - `APIErrorObject object`

        - `type: "api_error"`

          The broad category of the error.

          default: api_error

        - `message: string`

          A human-readable explanation of the error. Its wording can change, so don't match on it.

          default: Internal server error

      - `OverloadedErrorObject object`

        - `type: "overloaded_error"`

          The broad category of the error.

          default: overloaded_error

        - `message: string`

          A human-readable explanation of the error. Its wording can change, so don't match on it.

          default: Overloaded

    - `request_id: string or null`

### Message Batch Expired Result

- `MessageBatchExpiredResult object`

  - `type: "expired"`

    default: expired

### Message Batch Individual Response

- `MessageBatchIndividualResponse object`

  This is a single line in the response `.jsonl` file and does not represent the response as a whole.

  - `custom_id: string`

    Developer-provided ID created for each request in a Message Batch. Useful for matching results to requests, as results may be given out of request order.

    Must be unique for each request within the Message Batch.

  - `result: MessageBatchResult`

    Processing result for this request.

    Contains a Message output if processing was successful, an error response if processing failed, or the reason why processing was not attempted, such as cancellation or expiration.

    - `MessageBatchSucceededResult object`

      - `type: "succeeded"`

        default: succeeded

      - `message: Message`

        - `type: "message"`

          Object type.

          For Messages, this is always `"message"`.

          default: message

        - `id: string`

          Unique object identifier.

          The format and length of IDs may change over time.

        - `container: Container or null`

          Information about the container used in this request.

          This will be non-null if a container tool (e.g. code execution) was used.

          - `id: string`

            Identifier for the container used in this request

          - `expires_at: string`

            The time at which the container will expire.

            format: date-time

          - `skills: array of ContainerSkill or null`

            Skills loaded in the container

            - `type: "anthropic" or "custom"`

              Type of skill - either 'anthropic' (built-in) or 'custom' (user-defined)

              - `"anthropic"`

              - `"custom"`

            - `skill_id: string`

              Skill ID

              minLength: 1, maxLength: 64

            - `version: string`

              The resolved version: a skill version ID for custom skills.

              minLength: 1, maxLength: 64

        - `content: array of ContentBlock`

          Content generated by the model.

          This is an array of content blocks, each of which has a `type` that determines its shape.

          Example:

          ```json
          [{"type": "text", "text": "Hi, I'm Claude."}]
          ```

          If the request input `messages` ended with an `assistant` turn, then the response `content` will continue directly from that last turn. You can use this to constrain the model's output.

          For example, if the input `messages` were:

          ```json
          [
            {"role": "user", "content": "What's the Greek name for Sun? (A) Sol (B) Helios (C) Sun"},
            {"role": "assistant", "content": "The best answer is ("}
          ]
          ```

          Then the response `content` might be:

          ```json
          [{"type": "text", "text": "B)"}]
          ```

          - `TextBlock object`

            - `type: "text"`

              default: text

            - `citations: array of TextCitation or null`

              Citations supporting the text block.

              The type of citation returned will depend on the type of document being cited. Citing a PDF results in `page_location`, plain text results in `char_location`, and content document results in `content_block_location`.

              - `CitationCharLocation object`

                - `type: "char_location"`

                  default: char_location

                - `cited_text: string`

                - `document_index: number`

                  minimum: 0

                - `document_title: string or null`

                - `end_char_index: number`

                - `file_id: string or null`

                - `start_char_index: number`

                  minimum: 0

              - `CitationPageLocation object`

                - `type: "page_location"`

                  default: page_location

                - `cited_text: string`

                - `document_index: number`

                  minimum: 0

                - `document_title: string or null`

                - `end_page_number: number`

                - `file_id: string or null`

                - `start_page_number: number`

                  minimum: 1

              - `CitationContentBlockLocation object`

                - `type: "content_block_location"`

                  default: content_block_location

                - `cited_text: string`

                  The full text of the cited block range, concatenated.

                  Always equals the contents of `content[start_block_index:end_block_index]` joined together. The text block is the minimal citable unit; this field is never a substring of a single block. Not counted toward output tokens, and not counted toward input tokens when sent back in subsequent turns.

                - `document_index: number`

                  minimum: 0

                - `document_title: string or null`

                - `end_block_index: number`

                  Exclusive 0-based end index of the cited block range in the source's `content` array.

                  Always greater than `start_block_index`; a single-block citation has `end_block_index = start_block_index + 1`.

                - `file_id: string or null`

                - `start_block_index: number`

                  0-based index of the first cited block in the source's `content` array.

                  minimum: 0

              - `CitationsWebSearchResultLocation object`

                - `type: "web_search_result_location"`

                  default: web_search_result_location

                - `cited_text: string`

                - `encrypted_index: string`

                - `title: string or null`

                  maxLength: 512

                - `url: string`

              - `CitationsSearchResultLocation object`

                - `type: "search_result_location"`

                  default: search_result_location

                - `cited_text: string`

                  The full text of the cited block range, concatenated.

                  Always equals the contents of `content[start_block_index:end_block_index]` joined together. The text block is the minimal citable unit; this field is never a substring of a single block. Not counted toward output tokens, and not counted toward input tokens when sent back in subsequent turns.

                - `end_block_index: number`

                  Exclusive 0-based end index of the cited block range in the source's `content` array.

                  Always greater than `start_block_index`; a single-block citation has `end_block_index = start_block_index + 1`.

                - `search_result_index: number`

                  0-based index of the cited search result among all `search_result` content blocks in the request, in the order they appear across messages and tool results.

                  Counted separately from `document_index`; server-side web search results are not included in this count.

                  minimum: 0

                - `source: string`

                - `start_block_index: number`

                  0-based index of the first cited block in the source's `content` array.

                  minimum: 0

                - `title: string or null`

            - `text: string`

          - `ThinkingBlock object`

            - `type: "thinking"`

              default: thinking

            - `signature: string`

              A value used to verify that this thinking block was generated by Claude when it is passed back to the API.

              This is an opaque field and should not be interpreted or parsed. When passing thinking blocks back to the API (required when using tools with extended thinking), pass them back exactly as received, with this field intact.

              See [extended thinking](https://platform.claude.com/docs/en/build-with-claude/extended-thinking?sdk=http) for details.

            - `thinking: string`

              The text of Claude's thinking process for this block.

          - `RedactedThinkingBlock object`

            - `type: "redacted_thinking"`

              default: redacted_thinking

            - `data: string`

              The contents of this redacted thinking block, returned when portions of the model's thinking were safety-redacted. This field is opaque and encrypted, with no readable content.

              Pass `redacted_thinking` blocks back to the API unchanged when continuing a multi-turn conversation.

              See [extended thinking](https://platform.claude.com/docs/en/build-with-claude/extended-thinking?sdk=http#redacted-thinking-blocks) for details.

          - `ToolUseBlock object`

            - `type: "tool_use"`

              default: tool_use

            - `id: string`

              pattern: ^[a-zA-Z0-9_-]+$

            - `caller: DirectCaller or ServerToolCaller or ServerToolCaller20260120`

              default: {"type":"direct"}

              - `DirectCaller object`

                Tool invocation directly from the model.

                - `type: "direct"`

              - `ServerToolCaller object`

                Tool invocation generated by a server-side tool.

                - `type: "code_execution_20250825"`

                - `tool_id: string`

                  pattern: ^srvtoolu_[a-zA-Z0-9_]+$

              - `ServerToolCaller20260120 object`

                - `type: "code_execution_20260120"`

                - `tool_id: string`

                  pattern: ^srvtoolu_[a-zA-Z0-9_]+$

            - `input: map[unknown]`

            - `name: string`

              minLength: 1

            - `toolset_name: optional string or null`

              For a toolset member tool_use, the toolset family.

              minLength: 1, maxLength: 64, pattern: ^[a-zA-Z0-9_-]+$

          - `ServerToolUseBlock object`

            - `type: "server_tool_use"`

              default: server_tool_use

            - `id: string`

              pattern: ^srvtoolu_[a-zA-Z0-9_]+$

            - `caller: DirectCaller or ServerToolCaller or ServerToolCaller20260120`

              default: {"type":"direct"}

              - `DirectCaller object`

                Tool invocation directly from the model.

              - `ServerToolCaller object`

                Tool invocation generated by a server-side tool.

              - `ServerToolCaller20260120 object`

            - `input: map[unknown]`

            - `name: "web_search" or "web_fetch" or "code_execution" or 4 more`

              - `"web_search"`

              - `"web_fetch"`

              - `"code_execution"`

              - `"bash_code_execution"`

              - `"text_editor_code_execution"`

              - `"tool_search_tool_regex"`

              - `"tool_search_tool_bm25"`

          - `WebSearchToolResultBlock object`

            - `type: "web_search_tool_result"`

              default: web_search_tool_result

            - `caller: DirectCaller or ServerToolCaller or ServerToolCaller20260120`

              default: {"type":"direct"}

              - `DirectCaller object`

                Tool invocation directly from the model.

              - `ServerToolCaller object`

                Tool invocation generated by a server-side tool.

              - `ServerToolCaller20260120 object`

            - `content: WebSearchToolResultBlockContent`

              - `WebSearchToolResultErrorObject object`

                - `type: "web_search_tool_result_error"`

                  default: web_search_tool_result_error

                - `error_code: WebSearchToolResultErrorCode`

                  - `"invalid_tool_input"`

                  - `"unavailable"`

                  - `"max_uses_exceeded"`

                  - `"too_many_requests"`

                  - `"query_too_long"`

                  - `"request_too_large"`

              - `array of WebSearchResultBlock`

                - `type: "web_search_result"`

                  default: web_search_result

                - `encrypted_content: string`

                - `page_age: string or null`

                - `title: string`

                - `url: string`

            - `tool_use_id: string`

              pattern: ^srvtoolu_[a-zA-Z0-9_]+$

          - `WebFetchToolResultBlock object`

            - `type: "web_fetch_tool_result"`

              default: web_fetch_tool_result

            - `caller: DirectCaller or ServerToolCaller or ServerToolCaller20260120`

              default: {"type":"direct"}

              - `DirectCaller object`

                Tool invocation directly from the model.

              - `ServerToolCaller object`

                Tool invocation generated by a server-side tool.

              - `ServerToolCaller20260120 object`

            - `content: WebFetchToolResultErrorBlock or WebFetchBlock`

              - `WebFetchToolResultErrorBlock object`

                - `type: "web_fetch_tool_result_error"`

                  default: web_fetch_tool_result_error

                - `error_code: WebFetchToolResultErrorCode`

                  - `"invalid_tool_input"`

                  - `"url_too_long"`

                  - `"url_not_allowed"`

                  - `"url_not_in_prior_context"`

                  - `"url_not_accessible"`

                  - `"unsupported_content_type"`

                  - `"too_many_requests"`

                  - `"max_uses_exceeded"`

                  - `"unavailable"`

                  - `"content_too_large"`

              - `WebFetchBlock object`

                - `type: "web_fetch_result"`

                  default: web_fetch_result

                - `content: DocumentBlock`

                  - `type: "document"`

                    default: document

                  - `citations: CitationsConfig or null`

                    Citation configuration for the document

                    - `enabled: boolean`

                      default: false

                  - `source: Base64PDFSource or PlainTextSource`

                    - `Base64PDFSource object`

                      - `type: "base64"`

                      - `data: string`

                        format: byte

                      - `media_type: "application/pdf"`

                    - `PlainTextSource object`

                      - `type: "text"`

                      - `data: string`

                      - `media_type: "text/plain"`

                  - `title: string or null`

                    The title of the document

                - `retrieved_at: string or null`

                  ISO 8601 timestamp when the content was retrieved

                - `url: string`

                  Fetched content URL

            - `tool_use_id: string`

              pattern: ^srvtoolu_[a-zA-Z0-9_]+$

          - `CodeExecutionToolResultBlock object`

            - `type: "code_execution_tool_result"`

              default: code_execution_tool_result

            - `content: CodeExecutionToolResultBlockContent`

              - `CodeExecutionToolResultErrorObject object`

                - `type: "code_execution_tool_result_error"`

                  default: code_execution_tool_result_error

                - `error_code: CodeExecutionToolResultErrorCode`

                  - `"invalid_tool_input"`

                  - `"unavailable"`

                  - `"too_many_requests"`

                  - `"execution_time_exceeded"`

              - `CodeExecutionResultBlock object`

                - `type: "code_execution_result"`

                  default: code_execution_result

                - `content: array of CodeExecutionOutputBlock`

                  - `type: "code_execution_output"`

                    default: code_execution_output

                  - `file_id: string`

                - `return_code: number`

                - `stderr: string`

                - `stdout: string`

              - `EncryptedCodeExecutionResultBlock object`

                The output and exit code of Python code that Claude ran with the code execution tool, with standard output in encrypted form.

                The API returns this block in place of `code_execution_result` when the code called the web search tool.

                See the [programmatic tool calling guide](https://platform.claude.com/docs/en/agents-and-tools/tool-use/programmatic-tool-calling?sdk=http) to learn more about programmatic tool calling.

                - `type: "encrypted_code_execution_result"`

                  default: encrypted_code_execution_result

                - `content: array of CodeExecutionOutputBlock`

                  - `type: "code_execution_output"`

                    default: code_execution_output

                  - `file_id: string`

                - `encrypted_stdout: string`

                - `return_code: number`

                - `stderr: string`

            - `tool_use_id: string`

              pattern: ^srvtoolu_[a-zA-Z0-9_]+$

          - `BashCodeExecutionToolResultBlock object`

            - `type: "bash_code_execution_tool_result"`

              default: bash_code_execution_tool_result

            - `content: BashCodeExecutionToolResultErrorObject or BashCodeExecutionResultBlock`

              - `BashCodeExecutionToolResultErrorObject object`

                - `type: "bash_code_execution_tool_result_error"`

                  default: bash_code_execution_tool_result_error

                - `error_code: BashCodeExecutionToolResultErrorCode`

                  - `"invalid_tool_input"`

                  - `"unavailable"`

                  - `"too_many_requests"`

                  - `"execution_time_exceeded"`

                  - `"output_file_too_large"`

              - `BashCodeExecutionResultBlock object`

                - `type: "bash_code_execution_result"`

                  default: bash_code_execution_result

                - `content: array of BashCodeExecutionOutputBlock`

                  - `type: "bash_code_execution_output"`

                    default: bash_code_execution_output

                  - `file_id: string`

                - `return_code: number`

                - `stderr: string`

                - `stdout: string`

            - `tool_use_id: string`

              pattern: ^srvtoolu_[a-zA-Z0-9_]+$

          - `TextEditorCodeExecutionToolResultBlock object`

            - `type: "text_editor_code_execution_tool_result"`

              default: text_editor_code_execution_tool_result

            - `content: TextEditorCodeExecutionToolResultErrorObject or TextEditorCodeExecutionViewResultBlock or TextEditorCodeExecutionCreateResultBlock or TextEditorCodeExecutionStrReplaceResultBlock`

              - `TextEditorCodeExecutionToolResultErrorObject object`

                - `type: "text_editor_code_execution_tool_result_error"`

                  default: text_editor_code_execution_tool_result_error

                - `error_code: TextEditorCodeExecutionToolResultErrorCode`

                  - `"invalid_tool_input"`

                  - `"unavailable"`

                  - `"too_many_requests"`

                  - `"execution_time_exceeded"`

                  - `"file_not_found"`

                - `error_message: string or null`

              - `TextEditorCodeExecutionViewResultBlock object`

                - `type: "text_editor_code_execution_view_result"`

                  default: text_editor_code_execution_view_result

                - `content: string`

                - `file_type: "text" or "image" or "pdf"`

                  - `"text"`

                  - `"image"`

                  - `"pdf"`

                - `num_lines: number or null`

                - `start_line: number or null`

                - `total_lines: number or null`

              - `TextEditorCodeExecutionCreateResultBlock object`

                - `type: "text_editor_code_execution_create_result"`

                  default: text_editor_code_execution_create_result

                - `is_file_update: boolean`

              - `TextEditorCodeExecutionStrReplaceResultBlock object`

                - `type: "text_editor_code_execution_str_replace_result"`

                  default: text_editor_code_execution_str_replace_result

                - `lines: array of string or null`

                - `new_lines: number or null`

                - `new_start: number or null`

                - `old_lines: number or null`

                - `old_start: number or null`

            - `tool_use_id: string`

              pattern: ^srvtoolu_[a-zA-Z0-9_]+$

          - `ToolSearchToolResultBlock object`

            - `type: "tool_search_tool_result"`

              default: tool_search_tool_result

            - `content: ToolSearchToolResultErrorObject or ToolSearchToolSearchResultBlock`

              - `ToolSearchToolResultErrorObject object`

                - `type: "tool_search_tool_result_error"`

                  default: tool_search_tool_result_error

                - `error_code: ToolSearchToolResultErrorCode`

                  - `"invalid_tool_input"`

                  - `"unavailable"`

                  - `"too_many_requests"`

                  - `"execution_time_exceeded"`

                - `error_message: string or null`

              - `ToolSearchToolSearchResultBlock object`

                - `type: "tool_search_tool_search_result"`

                  default: tool_search_tool_search_result

                - `tool_references: array of ToolReferenceBlock`

                  - `type: "tool_reference"`

                    default: tool_reference

                  - `tool_name: string`

                    minLength: 1, maxLength: 256, pattern: ^[a-zA-Z0-9_-]{1,256}$

            - `tool_use_id: string`

              pattern: ^srvtoolu_[a-zA-Z0-9_]+$

          - `ContainerUploadBlock object`

            Response model for a file uploaded to the container.

            - `type: "container_upload"`

              default: container_upload

            - `file_id: string`

        - `diagnostics: Diagnostics or null`

          Request-level diagnostics. `null` when the request did not supply `diagnostics`, or when it did and no prompt-cache divergence was detected.

          - `cache_miss_reason: CacheMissReason or null`

            Explains why the prompt cache could not fully reuse the prefix from the request identified by `diagnostics.previous_message_id`. `null` means diagnosis is still pending — the response was serialized before the background comparison completed.

            - `CacheMissModelChanged object`

              A `cache_miss_reason` for a request whose `model` or `speed` differs from the previous request's.

              See the [cache diagnostics guide](https://platform.claude.com/docs/en/build-with-claude/cache-diagnostics?sdk=http#cache-miss-reason-types) to learn what to change for each reason.

              - `type: "model_changed"`

                default: model_changed

              - `cache_missed_input_tokens: number`

                Approximate number of input tokens that would have been read from cache had the prefix matched the previous request.

            - `CacheMissSystemChanged object`

              A `cache_miss_reason` for a request whose `system` differs from the previous request's.

              See the [cache diagnostics guide](https://platform.claude.com/docs/en/build-with-claude/cache-diagnostics?sdk=http#cache-miss-reason-types) to learn what to change for each reason.

              - `type: "system_changed"`

                default: system_changed

              - `cache_missed_input_tokens: number`

                Approximate number of input tokens that would have been read from cache had the prefix matched the previous request.

            - `CacheMissToolsChanged object`

              A `cache_miss_reason` for a request whose `tools` differ from the previous request's, for example because tools were added, removed, or reordered.

              See the [cache diagnostics guide](https://platform.claude.com/docs/en/build-with-claude/cache-diagnostics?sdk=http#cache-miss-reason-types) to learn what to change for each reason.

              - `type: "tools_changed"`

                default: tools_changed

              - `cache_missed_input_tokens: number`

                Approximate number of input tokens that would have been read from cache had the prefix matched the previous request.

            - `CacheMissMessagesChanged object`

              A `cache_miss_reason` for a request whose `messages` differ from the previous request's in an earlier entry, instead of only having entries appended. The `model`, `system`, and `tools` match.

              See the [cache diagnostics guide](https://platform.claude.com/docs/en/build-with-claude/cache-diagnostics?sdk=http#cache-miss-reason-types) to learn what to change for each reason.

              - `type: "messages_changed"`

                default: messages_changed

              - `cache_missed_input_tokens: number`

                Approximate number of input tokens that would have been read from cache had the prefix matched the previous request.

            - `CacheMissPreviousMessageNotFound object`

              A `cache_miss_reason` for when the API doesn't have a stored record of the request that `diagnostics.previous_message_id` references.

              This doesn't mean that this request changed.

              See the [cache diagnostics guide](https://platform.claude.com/docs/en/build-with-claude/cache-diagnostics?sdk=http#cache-miss-reason-types) to learn what to change for each reason.

              - `type: "previous_message_not_found"`

                default: previous_message_not_found

            - `CacheMissUnavailable object`

              A `cache_miss_reason` for when the API can't give a diagnosis. The request itself was processed normally.

              This includes a request whose `model`, `system`, and `tools` match the previous request's but whose other prompt-affecting parameters, such as `thinking` or `tool_choice`, differ.

              See the [cache diagnostics guide](https://platform.claude.com/docs/en/build-with-claude/cache-diagnostics?sdk=http#cache-miss-reason-types) to learn what to change for each reason.

              - `type: "unavailable"`

                default: unavailable

        - `model: Model`

          The model that will complete your prompt.

          See [models](https://docs.anthropic.com/en/docs/models-overview) for additional details and options.

          - `"claude-opus-5-6"`

            Powerful intelligence for coding, knowledge work, and long-running agents

          - `"claude-sonnet-5-6"`

            Efficient model for coding and agents

          - `"claude-fable-5-2"`

            Built for the most ambitious work in coding, enterprise workflows, and the sciences

          - `"claude-mythos-5-2"`

            Built for the most demanding cybersecurity and life sciences research, available through verification programs

          - `"claude-haiku-5-5"`

            Fastest model for high-volume, real-time tasks

          - `"claude-sonnet-5-5"`

            Efficient model for coding and agents

          - `"claude-fable-5-1"`

            Frontier intelligence for ambitious tasks across coding, scientific discovery, and enterprise workflows

          - `"claude-opus-5-5"`

            Powerful intelligence for coding, knowledge work, and long-running agents

          - `"claude-mythos-5-1"`

            Our most capable model for cybersecurity and biology research, available through trusted access programs

          - `"claude-sonnet-5"`

            Efficient model for coding and agents

          - `"claude-fable-5"`

            Next generation of intelligence for the hardest knowledge work and coding problems

          - `"claude-mythos-5"`

            Most capable model for cybersecurity and biology research

          - `"claude-opus-5"`

            Powerful intelligence for long-running agents and coding

          - `"claude-opus-4-8"`

            Powerful intelligence for long-running agents and coding

          - `"claude-opus-4-7"`

            Powerful intelligence for long-running agents and coding

          - `"claude-opus-4-6"`

            Powerful intelligence for long-running agents and coding

          - `"claude-sonnet-4-6"`

            Best combination of speed and intelligence

          - `"claude-haiku-4-5"`

          - `"claude-haiku-4-5-20251001"`

          - `"claude-opus-4-5"`

            **Deprecated**: Will reach end-of-life on January 22, 2027. Please migrate to claude-opus-5-5. Visit https://docs.anthropic.com/en/docs/resources/model-deprecations for more information.

            Powerful intelligence for long-running agents and coding

          - `"claude-opus-4-5-20251101"`

            **Deprecated**: Will reach end-of-life on January 22, 2027. Please migrate to claude-opus-5-5. Visit https://docs.anthropic.com/en/docs/resources/model-deprecations for more information.

            Powerful intelligence for long-running agents and coding

          - `string`

        - `role: "assistant"`

          Conversational role of the generated message.

          This will always be `"assistant"`.

          default: assistant

        - `stop_details: RefusalStopDetails or null`

          Structured information about why model output stopped.

          This is `null` when the `stop_reason` has no additional detail to report.

          - `type: "refusal"`

            default: refusal

          - `category: "cyber" or "bio" or "frontier_llm" or 3 more or null`

            The policy category that triggered the refusal.

            `null` when the refusal doesn't map to a named category.

            - `"cyber"`

              The request could enable cyber harm, such as malware or exploit development. Benign cybersecurity work can also trigger this category.

            - `"bio"`

              The request could enable biological harm, such as dangerous lab methods. Beneficial life sciences work can also trigger this category.

            - `"frontier_llm"`

              The request may involve work that could speed up frontier AI development. Adjacent AI research work can also trigger this category.

            - `"reasoning_extraction"`

              The request asks the model to reproduce its internal reasoning in the response text. To get reasoning in a structured form instead, use [adaptive thinking](https://platform.claude.com/docs/en/build-with-claude/adaptive-thinking?sdk=http).

            - `"general_harms"`

              The request could be related to an area that was determined as harmful. Benign work might sometimes trigger this category.

            - `"cryptanalysis"`

              The request could help with research aimed at breaking widely used cryptography deployed in real-world systems, including legacy or deprecated schemes, or at solving the math problems that this cryptography relies on. Benign math and cybersecurity work can also trigger this category.

          - `explanation: string or null`

            Human-readable explanation of the refusal.

            This text is not guaranteed to be stable. `null` when no explanation is available for the category.

        - `stop_reason: StopReason or null`

          The reason the response stopped.

          Possible values:

          * `"end_turn"`: The model reached a natural stopping point.
          * `"max_tokens"`: The response reached your `max_tokens` limit or the model's maximum.
          * `"stop_sequence"`: The model generated one of your `stop_sequences`.
          * `"tool_use"`: The model called one or more tools.
          * `"pause_turn"`: The API paused a long-running turn. To continue, send the response back as-is in another request.
          * `"refusal"`: Streaming classifiers intervened to handle a possible policy violation.
          * `"model_context_window_exceeded"`: The model reached its context window limit.
          * `"schema_enforcement_failed"`: The model's output didn't match the schema of your output format or strict tool. Discard the response, and don't run its tool calls.

          This value is null only in the `message_start` event of a streaming response.

          - `"end_turn"`

          - `"max_tokens"`

          - `"stop_sequence"`

          - `"tool_use"`

          - `"pause_turn"`

          - `"refusal"`

          - `"model_context_window_exceeded"`

          - `"schema_enforcement_failed"`

        - `stop_sequence: string or null`

          Which custom stop sequence was generated, if any.

          This value will be a non-null string if one of your custom stop sequences was generated.

        - `usage: Usage`

          Billing and rate-limit usage.

          Anthropic's API bills and rate-limits by token counts, as tokens represent the underlying cost to our systems.

          Under the hood, the API transforms requests into a format suitable for the model. The model's output then goes through a parsing stage before becoming an API response. As a result, the token counts in `usage` will not match one-to-one with the exact visible content of an API request or response.

          For example, `output_tokens` will be non-zero, even for an empty string response from Claude.

          Total input tokens in a request is the summation of `input_tokens`, `cache_creation_input_tokens`, and `cache_read_input_tokens`.

          - `cache_creation: CacheCreation or null`

            Breakdown of cached tokens by TTL

            - `ephemeral_1h_input_tokens: number`

              The number of input tokens used to create the 1 hour cache entry.

              default: 0, minimum: 0

            - `ephemeral_5m_input_tokens: number`

              The number of input tokens used to create the 5 minute cache entry.

              default: 0, minimum: 0

          - `cache_creation_input_tokens: number or null`

            The number of input tokens used to create the cache entry.

            minimum: 0

          - `cache_read_input_tokens: number or null`

            The number of input tokens read from the cache.

            minimum: 0

          - `inference_geo: string or null`

            The geographic region where inference was performed for this request.

          - `input_tokens: number`

            The number of input tokens which were used.

            minimum: 0

          - `output_tokens: number`

            The number of output tokens which were used.

            minimum: 0

          - `output_tokens_details: OutputTokensDetails or null`

            Breakdown of output tokens by category.

            `output_tokens` remains the inclusive, authoritative total used for billing.
            This object provides a read-only decomposition for observability — for example,
            how many of the billed output tokens were spent on internal reasoning that may
            have been summarized before being returned to you.

            - `thinking_tokens: number`

              Number of output tokens the model generated as internal reasoning, including
              the thinking-block delimiter tokens.

              Reflects the raw reasoning the model produced, not the (possibly shorter)
              summarized thinking text returned in the response body. It may differ from the model's exact
              generation count by a small number of tokens. Always ≤ `output_tokens`;
              `output_tokens - thinking_tokens` approximates the non-reasoning output.

              default: 0, minimum: 0

          - `server_tool_use: ServerToolUsage or null`

            The number of server tool requests.

            - `web_fetch_requests: number`

              The number of web fetch tool requests.

              default: 0, minimum: 0

            - `web_search_requests: number`

              The number of web search tool requests.

              default: 0, minimum: 0

          - `service_tier: "standard" or "priority" or "batch" or null`

            If the request used the priority, standard, or batch tier.

            - `"standard"`

            - `"priority"`

            - `"batch"`

          - `speed: "standard" or "fast" or null`

            The inference speed mode used for this request.

            - `"standard"`

            - `"fast"`

    - `MessageBatchErroredResult object`

      - `type: "errored"`

        default: errored

      - `error: ErrorResponse`

        - `type: "error"`

          default: error

        - `error: ErrorObject`

          - `InvalidRequestErrorObject object`

            - `type: "invalid_request_error"`

              The broad category of the error.

              default: invalid_request_error

            - `message: string`

              A human-readable explanation of the error. Its wording can change, so don't match on it.

              default: Invalid request

          - `AuthenticationErrorObject object`

            - `type: "authentication_error"`

              The broad category of the error.

              default: authentication_error

            - `message: string`

              A human-readable explanation of the error. Its wording can change, so don't match on it.

              default: Authentication error

          - `BillingErrorObject object`

            - `type: "billing_error"`

              The broad category of the error.

              default: billing_error

            - `message: string`

              A human-readable explanation of the error. Its wording can change, so don't match on it.

              default: Billing error

          - `PermissionErrorObject object`

            - `type: "permission_error"`

              The broad category of the error.

              default: permission_error

            - `message: string`

              A human-readable explanation of the error. Its wording can change, so don't match on it.

              default: Permission denied

          - `NotFoundErrorObject object`

            - `type: "not_found_error"`

              The broad category of the error.

              default: not_found_error

            - `message: string`

              A human-readable explanation of the error. Its wording can change, so don't match on it.

              default: Not found

          - `RateLimitErrorObject object`

            - `type: "rate_limit_error"`

              The broad category of the error.

              default: rate_limit_error

            - `message: string`

              A human-readable explanation of the error. Its wording can change, so don't match on it.

              default: Rate limited

          - `GatewayTimeoutErrorObject object`

            - `type: "timeout_error"`

              The broad category of the error.

              default: timeout_error

            - `message: string`

              A human-readable explanation of the error. Its wording can change, so don't match on it.

              default: Request timeout

          - `APIErrorObject object`

            - `type: "api_error"`

              The broad category of the error.

              default: api_error

            - `message: string`

              A human-readable explanation of the error. Its wording can change, so don't match on it.

              default: Internal server error

          - `OverloadedErrorObject object`

            - `type: "overloaded_error"`

              The broad category of the error.

              default: overloaded_error

            - `message: string`

              A human-readable explanation of the error. Its wording can change, so don't match on it.

              default: Overloaded

        - `request_id: string or null`

    - `MessageBatchCanceledResult object`

      - `type: "canceled"`

        default: canceled

    - `MessageBatchExpiredResult object`

      - `type: "expired"`

        default: expired

### Message Batch Request Counts

- `MessageBatchRequestCounts object`

  - `canceled: number`

    Number of requests in the Message Batch that have been canceled.

    This is zero until processing of the entire Message Batch has ended.

    default: 0

  - `errored: number`

    Number of requests in the Message Batch that encountered an error.

    This is zero until processing of the entire Message Batch has ended.

    default: 0

  - `expired: number`

    Number of requests in the Message Batch that have expired.

    This is zero until processing of the entire Message Batch has ended.

    default: 0

  - `processing: number`

    Number of requests in the Message Batch that are processing.

    default: 0

  - `succeeded: number`

    Number of requests in the Message Batch that have completed successfully.

    This is zero until processing of the entire Message Batch has ended.

    default: 0

### Message Batch Result

- `MessageBatchResult = MessageBatchSucceededResult or MessageBatchErroredResult or MessageBatchCanceledResult or MessageBatchExpiredResult`

  Processing result for this request.

  Contains a Message output if processing was successful, an error response if processing failed, or the reason why processing was not attempted, such as cancellation or expiration.

  - `MessageBatchSucceededResult object`

    - `type: "succeeded"`

      default: succeeded

    - `message: Message`

      - `type: "message"`

        Object type.

        For Messages, this is always `"message"`.

        default: message

      - `id: string`

        Unique object identifier.

        The format and length of IDs may change over time.

      - `container: Container or null`

        Information about the container used in this request.

        This will be non-null if a container tool (e.g. code execution) was used.

        - `id: string`

          Identifier for the container used in this request

        - `expires_at: string`

          The time at which the container will expire.

          format: date-time

        - `skills: array of ContainerSkill or null`

          Skills loaded in the container

          - `type: "anthropic" or "custom"`

            Type of skill - either 'anthropic' (built-in) or 'custom' (user-defined)

            - `"anthropic"`

            - `"custom"`

          - `skill_id: string`

            Skill ID

            minLength: 1, maxLength: 64

          - `version: string`

            The resolved version: a skill version ID for custom skills.

            minLength: 1, maxLength: 64

      - `content: array of ContentBlock`

        Content generated by the model.

        This is an array of content blocks, each of which has a `type` that determines its shape.

        Example:

        ```json
        [{"type": "text", "text": "Hi, I'm Claude."}]
        ```

        If the request input `messages` ended with an `assistant` turn, then the response `content` will continue directly from that last turn. You can use this to constrain the model's output.

        For example, if the input `messages` were:

        ```json
        [
          {"role": "user", "content": "What's the Greek name for Sun? (A) Sol (B) Helios (C) Sun"},
          {"role": "assistant", "content": "The best answer is ("}
        ]
        ```

        Then the response `content` might be:

        ```json
        [{"type": "text", "text": "B)"}]
        ```

        - `TextBlock object`

          - `type: "text"`

            default: text

          - `citations: array of TextCitation or null`

            Citations supporting the text block.

            The type of citation returned will depend on the type of document being cited. Citing a PDF results in `page_location`, plain text results in `char_location`, and content document results in `content_block_location`.

            - `CitationCharLocation object`

              - `type: "char_location"`

                default: char_location

              - `cited_text: string`

              - `document_index: number`

                minimum: 0

              - `document_title: string or null`

              - `end_char_index: number`

              - `file_id: string or null`

              - `start_char_index: number`

                minimum: 0

            - `CitationPageLocation object`

              - `type: "page_location"`

                default: page_location

              - `cited_text: string`

              - `document_index: number`

                minimum: 0

              - `document_title: string or null`

              - `end_page_number: number`

              - `file_id: string or null`

              - `start_page_number: number`

                minimum: 1

            - `CitationContentBlockLocation object`

              - `type: "content_block_location"`

                default: content_block_location

              - `cited_text: string`

                The full text of the cited block range, concatenated.

                Always equals the contents of `content[start_block_index:end_block_index]` joined together. The text block is the minimal citable unit; this field is never a substring of a single block. Not counted toward output tokens, and not counted toward input tokens when sent back in subsequent turns.

              - `document_index: number`

                minimum: 0

              - `document_title: string or null`

              - `end_block_index: number`

                Exclusive 0-based end index of the cited block range in the source's `content` array.

                Always greater than `start_block_index`; a single-block citation has `end_block_index = start_block_index + 1`.

              - `file_id: string or null`

              - `start_block_index: number`

                0-based index of the first cited block in the source's `content` array.

                minimum: 0

            - `CitationsWebSearchResultLocation object`

              - `type: "web_search_result_location"`

                default: web_search_result_location

              - `cited_text: string`

              - `encrypted_index: string`

              - `title: string or null`

                maxLength: 512

              - `url: string`

            - `CitationsSearchResultLocation object`

              - `type: "search_result_location"`

                default: search_result_location

              - `cited_text: string`

                The full text of the cited block range, concatenated.

                Always equals the contents of `content[start_block_index:end_block_index]` joined together. The text block is the minimal citable unit; this field is never a substring of a single block. Not counted toward output tokens, and not counted toward input tokens when sent back in subsequent turns.

              - `end_block_index: number`

                Exclusive 0-based end index of the cited block range in the source's `content` array.

                Always greater than `start_block_index`; a single-block citation has `end_block_index = start_block_index + 1`.

              - `search_result_index: number`

                0-based index of the cited search result among all `search_result` content blocks in the request, in the order they appear across messages and tool results.

                Counted separately from `document_index`; server-side web search results are not included in this count.

                minimum: 0

              - `source: string`

              - `start_block_index: number`

                0-based index of the first cited block in the source's `content` array.

                minimum: 0

              - `title: string or null`

          - `text: string`

        - `ThinkingBlock object`

          - `type: "thinking"`

            default: thinking

          - `signature: string`

            A value used to verify that this thinking block was generated by Claude when it is passed back to the API.

            This is an opaque field and should not be interpreted or parsed. When passing thinking blocks back to the API (required when using tools with extended thinking), pass them back exactly as received, with this field intact.

            See [extended thinking](https://platform.claude.com/docs/en/build-with-claude/extended-thinking?sdk=http) for details.

          - `thinking: string`

            The text of Claude's thinking process for this block.

        - `RedactedThinkingBlock object`

          - `type: "redacted_thinking"`

            default: redacted_thinking

          - `data: string`

            The contents of this redacted thinking block, returned when portions of the model's thinking were safety-redacted. This field is opaque and encrypted, with no readable content.

            Pass `redacted_thinking` blocks back to the API unchanged when continuing a multi-turn conversation.

            See [extended thinking](https://platform.claude.com/docs/en/build-with-claude/extended-thinking?sdk=http#redacted-thinking-blocks) for details.

        - `ToolUseBlock object`

          - `type: "tool_use"`

            default: tool_use

          - `id: string`

            pattern: ^[a-zA-Z0-9_-]+$

          - `caller: DirectCaller or ServerToolCaller or ServerToolCaller20260120`

            default: {"type":"direct"}

            - `DirectCaller object`

              Tool invocation directly from the model.

              - `type: "direct"`

            - `ServerToolCaller object`

              Tool invocation generated by a server-side tool.

              - `type: "code_execution_20250825"`

              - `tool_id: string`

                pattern: ^srvtoolu_[a-zA-Z0-9_]+$

            - `ServerToolCaller20260120 object`

              - `type: "code_execution_20260120"`

              - `tool_id: string`

                pattern: ^srvtoolu_[a-zA-Z0-9_]+$

          - `input: map[unknown]`

          - `name: string`

            minLength: 1

          - `toolset_name: optional string or null`

            For a toolset member tool_use, the toolset family.

            minLength: 1, maxLength: 64, pattern: ^[a-zA-Z0-9_-]+$

        - `ServerToolUseBlock object`

          - `type: "server_tool_use"`

            default: server_tool_use

          - `id: string`

            pattern: ^srvtoolu_[a-zA-Z0-9_]+$

          - `caller: DirectCaller or ServerToolCaller or ServerToolCaller20260120`

            default: {"type":"direct"}

            - `DirectCaller object`

              Tool invocation directly from the model.

            - `ServerToolCaller object`

              Tool invocation generated by a server-side tool.

            - `ServerToolCaller20260120 object`

          - `input: map[unknown]`

          - `name: "web_search" or "web_fetch" or "code_execution" or 4 more`

            - `"web_search"`

            - `"web_fetch"`

            - `"code_execution"`

            - `"bash_code_execution"`

            - `"text_editor_code_execution"`

            - `"tool_search_tool_regex"`

            - `"tool_search_tool_bm25"`

        - `WebSearchToolResultBlock object`

          - `type: "web_search_tool_result"`

            default: web_search_tool_result

          - `caller: DirectCaller or ServerToolCaller or ServerToolCaller20260120`

            default: {"type":"direct"}

            - `DirectCaller object`

              Tool invocation directly from the model.

            - `ServerToolCaller object`

              Tool invocation generated by a server-side tool.

            - `ServerToolCaller20260120 object`

          - `content: WebSearchToolResultBlockContent`

            - `WebSearchToolResultErrorObject object`

              - `type: "web_search_tool_result_error"`

                default: web_search_tool_result_error

              - `error_code: WebSearchToolResultErrorCode`

                - `"invalid_tool_input"`

                - `"unavailable"`

                - `"max_uses_exceeded"`

                - `"too_many_requests"`

                - `"query_too_long"`

                - `"request_too_large"`

            - `array of WebSearchResultBlock`

              - `type: "web_search_result"`

                default: web_search_result

              - `encrypted_content: string`

              - `page_age: string or null`

              - `title: string`

              - `url: string`

          - `tool_use_id: string`

            pattern: ^srvtoolu_[a-zA-Z0-9_]+$

        - `WebFetchToolResultBlock object`

          - `type: "web_fetch_tool_result"`

            default: web_fetch_tool_result

          - `caller: DirectCaller or ServerToolCaller or ServerToolCaller20260120`

            default: {"type":"direct"}

            - `DirectCaller object`

              Tool invocation directly from the model.

            - `ServerToolCaller object`

              Tool invocation generated by a server-side tool.

            - `ServerToolCaller20260120 object`

          - `content: WebFetchToolResultErrorBlock or WebFetchBlock`

            - `WebFetchToolResultErrorBlock object`

              - `type: "web_fetch_tool_result_error"`

                default: web_fetch_tool_result_error

              - `error_code: WebFetchToolResultErrorCode`

                - `"invalid_tool_input"`

                - `"url_too_long"`

                - `"url_not_allowed"`

                - `"url_not_in_prior_context"`

                - `"url_not_accessible"`

                - `"unsupported_content_type"`

                - `"too_many_requests"`

                - `"max_uses_exceeded"`

                - `"unavailable"`

                - `"content_too_large"`

            - `WebFetchBlock object`

              - `type: "web_fetch_result"`

                default: web_fetch_result

              - `content: DocumentBlock`

                - `type: "document"`

                  default: document

                - `citations: CitationsConfig or null`

                  Citation configuration for the document

                  - `enabled: boolean`

                    default: false

                - `source: Base64PDFSource or PlainTextSource`

                  - `Base64PDFSource object`

                    - `type: "base64"`

                    - `data: string`

                      format: byte

                    - `media_type: "application/pdf"`

                  - `PlainTextSource object`

                    - `type: "text"`

                    - `data: string`

                    - `media_type: "text/plain"`

                - `title: string or null`

                  The title of the document

              - `retrieved_at: string or null`

                ISO 8601 timestamp when the content was retrieved

              - `url: string`

                Fetched content URL

          - `tool_use_id: string`

            pattern: ^srvtoolu_[a-zA-Z0-9_]+$

        - `CodeExecutionToolResultBlock object`

          - `type: "code_execution_tool_result"`

            default: code_execution_tool_result

          - `content: CodeExecutionToolResultBlockContent`

            - `CodeExecutionToolResultErrorObject object`

              - `type: "code_execution_tool_result_error"`

                default: code_execution_tool_result_error

              - `error_code: CodeExecutionToolResultErrorCode`

                - `"invalid_tool_input"`

                - `"unavailable"`

                - `"too_many_requests"`

                - `"execution_time_exceeded"`

            - `CodeExecutionResultBlock object`

              - `type: "code_execution_result"`

                default: code_execution_result

              - `content: array of CodeExecutionOutputBlock`

                - `type: "code_execution_output"`

                  default: code_execution_output

                - `file_id: string`

              - `return_code: number`

              - `stderr: string`

              - `stdout: string`

            - `EncryptedCodeExecutionResultBlock object`

              The output and exit code of Python code that Claude ran with the code execution tool, with standard output in encrypted form.

              The API returns this block in place of `code_execution_result` when the code called the web search tool.

              See the [programmatic tool calling guide](https://platform.claude.com/docs/en/agents-and-tools/tool-use/programmatic-tool-calling?sdk=http) to learn more about programmatic tool calling.

              - `type: "encrypted_code_execution_result"`

                default: encrypted_code_execution_result

              - `content: array of CodeExecutionOutputBlock`

                - `type: "code_execution_output"`

                  default: code_execution_output

                - `file_id: string`

              - `encrypted_stdout: string`

              - `return_code: number`

              - `stderr: string`

          - `tool_use_id: string`

            pattern: ^srvtoolu_[a-zA-Z0-9_]+$

        - `BashCodeExecutionToolResultBlock object`

          - `type: "bash_code_execution_tool_result"`

            default: bash_code_execution_tool_result

          - `content: BashCodeExecutionToolResultErrorObject or BashCodeExecutionResultBlock`

            - `BashCodeExecutionToolResultErrorObject object`

              - `type: "bash_code_execution_tool_result_error"`

                default: bash_code_execution_tool_result_error

              - `error_code: BashCodeExecutionToolResultErrorCode`

                - `"invalid_tool_input"`

                - `"unavailable"`

                - `"too_many_requests"`

                - `"execution_time_exceeded"`

                - `"output_file_too_large"`

            - `BashCodeExecutionResultBlock object`

              - `type: "bash_code_execution_result"`

                default: bash_code_execution_result

              - `content: array of BashCodeExecutionOutputBlock`

                - `type: "bash_code_execution_output"`

                  default: bash_code_execution_output

                - `file_id: string`

              - `return_code: number`

              - `stderr: string`

              - `stdout: string`

          - `tool_use_id: string`

            pattern: ^srvtoolu_[a-zA-Z0-9_]+$

        - `TextEditorCodeExecutionToolResultBlock object`

          - `type: "text_editor_code_execution_tool_result"`

            default: text_editor_code_execution_tool_result

          - `content: TextEditorCodeExecutionToolResultErrorObject or TextEditorCodeExecutionViewResultBlock or TextEditorCodeExecutionCreateResultBlock or TextEditorCodeExecutionStrReplaceResultBlock`

            - `TextEditorCodeExecutionToolResultErrorObject object`

              - `type: "text_editor_code_execution_tool_result_error"`

                default: text_editor_code_execution_tool_result_error

              - `error_code: TextEditorCodeExecutionToolResultErrorCode`

                - `"invalid_tool_input"`

                - `"unavailable"`

                - `"too_many_requests"`

                - `"execution_time_exceeded"`

                - `"file_not_found"`

              - `error_message: string or null`

            - `TextEditorCodeExecutionViewResultBlock object`

              - `type: "text_editor_code_execution_view_result"`

                default: text_editor_code_execution_view_result

              - `content: string`

              - `file_type: "text" or "image" or "pdf"`

                - `"text"`

                - `"image"`

                - `"pdf"`

              - `num_lines: number or null`

              - `start_line: number or null`

              - `total_lines: number or null`

            - `TextEditorCodeExecutionCreateResultBlock object`

              - `type: "text_editor_code_execution_create_result"`

                default: text_editor_code_execution_create_result

              - `is_file_update: boolean`

            - `TextEditorCodeExecutionStrReplaceResultBlock object`

              - `type: "text_editor_code_execution_str_replace_result"`

                default: text_editor_code_execution_str_replace_result

              - `lines: array of string or null`

              - `new_lines: number or null`

              - `new_start: number or null`

              - `old_lines: number or null`

              - `old_start: number or null`

          - `tool_use_id: string`

            pattern: ^srvtoolu_[a-zA-Z0-9_]+$

        - `ToolSearchToolResultBlock object`

          - `type: "tool_search_tool_result"`

            default: tool_search_tool_result

          - `content: ToolSearchToolResultErrorObject or ToolSearchToolSearchResultBlock`

            - `ToolSearchToolResultErrorObject object`

              - `type: "tool_search_tool_result_error"`

                default: tool_search_tool_result_error

              - `error_code: ToolSearchToolResultErrorCode`

                - `"invalid_tool_input"`

                - `"unavailable"`

                - `"too_many_requests"`

                - `"execution_time_exceeded"`

              - `error_message: string or null`

            - `ToolSearchToolSearchResultBlock object`

              - `type: "tool_search_tool_search_result"`

                default: tool_search_tool_search_result

              - `tool_references: array of ToolReferenceBlock`

                - `type: "tool_reference"`

                  default: tool_reference

                - `tool_name: string`

                  minLength: 1, maxLength: 256, pattern: ^[a-zA-Z0-9_-]{1,256}$

          - `tool_use_id: string`

            pattern: ^srvtoolu_[a-zA-Z0-9_]+$

        - `ContainerUploadBlock object`

          Response model for a file uploaded to the container.

          - `type: "container_upload"`

            default: container_upload

          - `file_id: string`

      - `diagnostics: Diagnostics or null`

        Request-level diagnostics. `null` when the request did not supply `diagnostics`, or when it did and no prompt-cache divergence was detected.

        - `cache_miss_reason: CacheMissReason or null`

          Explains why the prompt cache could not fully reuse the prefix from the request identified by `diagnostics.previous_message_id`. `null` means diagnosis is still pending — the response was serialized before the background comparison completed.

          - `CacheMissModelChanged object`

            A `cache_miss_reason` for a request whose `model` or `speed` differs from the previous request's.

            See the [cache diagnostics guide](https://platform.claude.com/docs/en/build-with-claude/cache-diagnostics?sdk=http#cache-miss-reason-types) to learn what to change for each reason.

            - `type: "model_changed"`

              default: model_changed

            - `cache_missed_input_tokens: number`

              Approximate number of input tokens that would have been read from cache had the prefix matched the previous request.

          - `CacheMissSystemChanged object`

            A `cache_miss_reason` for a request whose `system` differs from the previous request's.

            See the [cache diagnostics guide](https://platform.claude.com/docs/en/build-with-claude/cache-diagnostics?sdk=http#cache-miss-reason-types) to learn what to change for each reason.

            - `type: "system_changed"`

              default: system_changed

            - `cache_missed_input_tokens: number`

              Approximate number of input tokens that would have been read from cache had the prefix matched the previous request.

          - `CacheMissToolsChanged object`

            A `cache_miss_reason` for a request whose `tools` differ from the previous request's, for example because tools were added, removed, or reordered.

            See the [cache diagnostics guide](https://platform.claude.com/docs/en/build-with-claude/cache-diagnostics?sdk=http#cache-miss-reason-types) to learn what to change for each reason.

            - `type: "tools_changed"`

              default: tools_changed

            - `cache_missed_input_tokens: number`

              Approximate number of input tokens that would have been read from cache had the prefix matched the previous request.

          - `CacheMissMessagesChanged object`

            A `cache_miss_reason` for a request whose `messages` differ from the previous request's in an earlier entry, instead of only having entries appended. The `model`, `system`, and `tools` match.

            See the [cache diagnostics guide](https://platform.claude.com/docs/en/build-with-claude/cache-diagnostics?sdk=http#cache-miss-reason-types) to learn what to change for each reason.

            - `type: "messages_changed"`

              default: messages_changed

            - `cache_missed_input_tokens: number`

              Approximate number of input tokens that would have been read from cache had the prefix matched the previous request.

          - `CacheMissPreviousMessageNotFound object`

            A `cache_miss_reason` for when the API doesn't have a stored record of the request that `diagnostics.previous_message_id` references.

            This doesn't mean that this request changed.

            See the [cache diagnostics guide](https://platform.claude.com/docs/en/build-with-claude/cache-diagnostics?sdk=http#cache-miss-reason-types) to learn what to change for each reason.

            - `type: "previous_message_not_found"`

              default: previous_message_not_found

          - `CacheMissUnavailable object`

            A `cache_miss_reason` for when the API can't give a diagnosis. The request itself was processed normally.

            This includes a request whose `model`, `system`, and `tools` match the previous request's but whose other prompt-affecting parameters, such as `thinking` or `tool_choice`, differ.

            See the [cache diagnostics guide](https://platform.claude.com/docs/en/build-with-claude/cache-diagnostics?sdk=http#cache-miss-reason-types) to learn what to change for each reason.

            - `type: "unavailable"`

              default: unavailable

      - `model: Model`

        The model that will complete your prompt.

        See [models](https://docs.anthropic.com/en/docs/models-overview) for additional details and options.

        - `"claude-opus-5-6"`

          Powerful intelligence for coding, knowledge work, and long-running agents

        - `"claude-sonnet-5-6"`

          Efficient model for coding and agents

        - `"claude-fable-5-2"`

          Built for the most ambitious work in coding, enterprise workflows, and the sciences

        - `"claude-mythos-5-2"`

          Built for the most demanding cybersecurity and life sciences research, available through verification programs

        - `"claude-haiku-5-5"`

          Fastest model for high-volume, real-time tasks

        - `"claude-sonnet-5-5"`

          Efficient model for coding and agents

        - `"claude-fable-5-1"`

          Frontier intelligence for ambitious tasks across coding, scientific discovery, and enterprise workflows

        - `"claude-opus-5-5"`

          Powerful intelligence for coding, knowledge work, and long-running agents

        - `"claude-mythos-5-1"`

          Our most capable model for cybersecurity and biology research, available through trusted access programs

        - `"claude-sonnet-5"`

          Efficient model for coding and agents

        - `"claude-fable-5"`

          Next generation of intelligence for the hardest knowledge work and coding problems

        - `"claude-mythos-5"`

          Most capable model for cybersecurity and biology research

        - `"claude-opus-5"`

          Powerful intelligence for long-running agents and coding

        - `"claude-opus-4-8"`

          Powerful intelligence for long-running agents and coding

        - `"claude-opus-4-7"`

          Powerful intelligence for long-running agents and coding

        - `"claude-opus-4-6"`

          Powerful intelligence for long-running agents and coding

        - `"claude-sonnet-4-6"`

          Best combination of speed and intelligence

        - `"claude-haiku-4-5"`

        - `"claude-haiku-4-5-20251001"`

        - `"claude-opus-4-5"`

          **Deprecated**: Will reach end-of-life on January 22, 2027. Please migrate to claude-opus-5-5. Visit https://docs.anthropic.com/en/docs/resources/model-deprecations for more information.

          Powerful intelligence for long-running agents and coding

        - `"claude-opus-4-5-20251101"`

          **Deprecated**: Will reach end-of-life on January 22, 2027. Please migrate to claude-opus-5-5. Visit https://docs.anthropic.com/en/docs/resources/model-deprecations for more information.

          Powerful intelligence for long-running agents and coding

        - `string`

      - `role: "assistant"`

        Conversational role of the generated message.

        This will always be `"assistant"`.

        default: assistant

      - `stop_details: RefusalStopDetails or null`

        Structured information about why model output stopped.

        This is `null` when the `stop_reason` has no additional detail to report.

        - `type: "refusal"`

          default: refusal

        - `category: "cyber" or "bio" or "frontier_llm" or 3 more or null`

          The policy category that triggered the refusal.

          `null` when the refusal doesn't map to a named category.

          - `"cyber"`

            The request could enable cyber harm, such as malware or exploit development. Benign cybersecurity work can also trigger this category.

          - `"bio"`

            The request could enable biological harm, such as dangerous lab methods. Beneficial life sciences work can also trigger this category.

          - `"frontier_llm"`

            The request may involve work that could speed up frontier AI development. Adjacent AI research work can also trigger this category.

          - `"reasoning_extraction"`

            The request asks the model to reproduce its internal reasoning in the response text. To get reasoning in a structured form instead, use [adaptive thinking](https://platform.claude.com/docs/en/build-with-claude/adaptive-thinking?sdk=http).

          - `"general_harms"`

            The request could be related to an area that was determined as harmful. Benign work might sometimes trigger this category.

          - `"cryptanalysis"`

            The request could help with research aimed at breaking widely used cryptography deployed in real-world systems, including legacy or deprecated schemes, or at solving the math problems that this cryptography relies on. Benign math and cybersecurity work can also trigger this category.

        - `explanation: string or null`

          Human-readable explanation of the refusal.

          This text is not guaranteed to be stable. `null` when no explanation is available for the category.

      - `stop_reason: StopReason or null`

        The reason the response stopped.

        Possible values:

        * `"end_turn"`: The model reached a natural stopping point.
        * `"max_tokens"`: The response reached your `max_tokens` limit or the model's maximum.
        * `"stop_sequence"`: The model generated one of your `stop_sequences`.
        * `"tool_use"`: The model called one or more tools.
        * `"pause_turn"`: The API paused a long-running turn. To continue, send the response back as-is in another request.
        * `"refusal"`: Streaming classifiers intervened to handle a possible policy violation.
        * `"model_context_window_exceeded"`: The model reached its context window limit.
        * `"schema_enforcement_failed"`: The model's output didn't match the schema of your output format or strict tool. Discard the response, and don't run its tool calls.

        This value is null only in the `message_start` event of a streaming response.

        - `"end_turn"`

        - `"max_tokens"`

        - `"stop_sequence"`

        - `"tool_use"`

        - `"pause_turn"`

        - `"refusal"`

        - `"model_context_window_exceeded"`

        - `"schema_enforcement_failed"`

      - `stop_sequence: string or null`

        Which custom stop sequence was generated, if any.

        This value will be a non-null string if one of your custom stop sequences was generated.

      - `usage: Usage`

        Billing and rate-limit usage.

        Anthropic's API bills and rate-limits by token counts, as tokens represent the underlying cost to our systems.

        Under the hood, the API transforms requests into a format suitable for the model. The model's output then goes through a parsing stage before becoming an API response. As a result, the token counts in `usage` will not match one-to-one with the exact visible content of an API request or response.

        For example, `output_tokens` will be non-zero, even for an empty string response from Claude.

        Total input tokens in a request is the summation of `input_tokens`, `cache_creation_input_tokens`, and `cache_read_input_tokens`.

        - `cache_creation: CacheCreation or null`

          Breakdown of cached tokens by TTL

          - `ephemeral_1h_input_tokens: number`

            The number of input tokens used to create the 1 hour cache entry.

            default: 0, minimum: 0

          - `ephemeral_5m_input_tokens: number`

            The number of input tokens used to create the 5 minute cache entry.

            default: 0, minimum: 0

        - `cache_creation_input_tokens: number or null`

          The number of input tokens used to create the cache entry.

          minimum: 0

        - `cache_read_input_tokens: number or null`

          The number of input tokens read from the cache.

          minimum: 0

        - `inference_geo: string or null`

          The geographic region where inference was performed for this request.

        - `input_tokens: number`

          The number of input tokens which were used.

          minimum: 0

        - `output_tokens: number`

          The number of output tokens which were used.

          minimum: 0

        - `output_tokens_details: OutputTokensDetails or null`

          Breakdown of output tokens by category.

          `output_tokens` remains the inclusive, authoritative total used for billing.
          This object provides a read-only decomposition for observability — for example,
          how many of the billed output tokens were spent on internal reasoning that may
          have been summarized before being returned to you.

          - `thinking_tokens: number`

            Number of output tokens the model generated as internal reasoning, including
            the thinking-block delimiter tokens.

            Reflects the raw reasoning the model produced, not the (possibly shorter)
            summarized thinking text returned in the response body. It may differ from the model's exact
            generation count by a small number of tokens. Always ≤ `output_tokens`;
            `output_tokens - thinking_tokens` approximates the non-reasoning output.

            default: 0, minimum: 0

        - `server_tool_use: ServerToolUsage or null`

          The number of server tool requests.

          - `web_fetch_requests: number`

            The number of web fetch tool requests.

            default: 0, minimum: 0

          - `web_search_requests: number`

            The number of web search tool requests.

            default: 0, minimum: 0

        - `service_tier: "standard" or "priority" or "batch" or null`

          If the request used the priority, standard, or batch tier.

          - `"standard"`

          - `"priority"`

          - `"batch"`

        - `speed: "standard" or "fast" or null`

          The inference speed mode used for this request.

          - `"standard"`

          - `"fast"`

  - `MessageBatchErroredResult object`

    - `type: "errored"`

      default: errored

    - `error: ErrorResponse`

      - `type: "error"`

        default: error

      - `error: ErrorObject`

        - `InvalidRequestErrorObject object`

          - `type: "invalid_request_error"`

            The broad category of the error.

            default: invalid_request_error

          - `message: string`

            A human-readable explanation of the error. Its wording can change, so don't match on it.

            default: Invalid request

        - `AuthenticationErrorObject object`

          - `type: "authentication_error"`

            The broad category of the error.

            default: authentication_error

          - `message: string`

            A human-readable explanation of the error. Its wording can change, so don't match on it.

            default: Authentication error

        - `BillingErrorObject object`

          - `type: "billing_error"`

            The broad category of the error.

            default: billing_error

          - `message: string`

            A human-readable explanation of the error. Its wording can change, so don't match on it.

            default: Billing error

        - `PermissionErrorObject object`

          - `type: "permission_error"`

            The broad category of the error.

            default: permission_error

          - `message: string`

            A human-readable explanation of the error. Its wording can change, so don't match on it.

            default: Permission denied

        - `NotFoundErrorObject object`

          - `type: "not_found_error"`

            The broad category of the error.

            default: not_found_error

          - `message: string`

            A human-readable explanation of the error. Its wording can change, so don't match on it.

            default: Not found

        - `RateLimitErrorObject object`

          - `type: "rate_limit_error"`

            The broad category of the error.

            default: rate_limit_error

          - `message: string`

            A human-readable explanation of the error. Its wording can change, so don't match on it.

            default: Rate limited

        - `GatewayTimeoutErrorObject object`

          - `type: "timeout_error"`

            The broad category of the error.

            default: timeout_error

          - `message: string`

            A human-readable explanation of the error. Its wording can change, so don't match on it.

            default: Request timeout

        - `APIErrorObject object`

          - `type: "api_error"`

            The broad category of the error.

            default: api_error

          - `message: string`

            A human-readable explanation of the error. Its wording can change, so don't match on it.

            default: Internal server error

        - `OverloadedErrorObject object`

          - `type: "overloaded_error"`

            The broad category of the error.

            default: overloaded_error

          - `message: string`

            A human-readable explanation of the error. Its wording can change, so don't match on it.

            default: Overloaded

      - `request_id: string or null`

  - `MessageBatchCanceledResult object`

    - `type: "canceled"`

      default: canceled

  - `MessageBatchExpiredResult object`

    - `type: "expired"`

      default: expired

### Message Batch Succeeded Result

- `MessageBatchSucceededResult object`

  - `type: "succeeded"`

    default: succeeded

  - `message: Message`

    - `type: "message"`

      Object type.

      For Messages, this is always `"message"`.

      default: message

    - `id: string`

      Unique object identifier.

      The format and length of IDs may change over time.

    - `container: Container or null`

      Information about the container used in this request.

      This will be non-null if a container tool (e.g. code execution) was used.

      - `id: string`

        Identifier for the container used in this request

      - `expires_at: string`

        The time at which the container will expire.

        format: date-time

      - `skills: array of ContainerSkill or null`

        Skills loaded in the container

        - `type: "anthropic" or "custom"`

          Type of skill - either 'anthropic' (built-in) or 'custom' (user-defined)

          - `"anthropic"`

          - `"custom"`

        - `skill_id: string`

          Skill ID

          minLength: 1, maxLength: 64

        - `version: string`

          The resolved version: a skill version ID for custom skills.

          minLength: 1, maxLength: 64

    - `content: array of ContentBlock`

      Content generated by the model.

      This is an array of content blocks, each of which has a `type` that determines its shape.

      Example:

      ```json
      [{"type": "text", "text": "Hi, I'm Claude."}]
      ```

      If the request input `messages` ended with an `assistant` turn, then the response `content` will continue directly from that last turn. You can use this to constrain the model's output.

      For example, if the input `messages` were:

      ```json
      [
        {"role": "user", "content": "What's the Greek name for Sun? (A) Sol (B) Helios (C) Sun"},
        {"role": "assistant", "content": "The best answer is ("}
      ]
      ```

      Then the response `content` might be:

      ```json
      [{"type": "text", "text": "B)"}]
      ```

      - `TextBlock object`

        - `type: "text"`

          default: text

        - `citations: array of TextCitation or null`

          Citations supporting the text block.

          The type of citation returned will depend on the type of document being cited. Citing a PDF results in `page_location`, plain text results in `char_location`, and content document results in `content_block_location`.

          - `CitationCharLocation object`

            - `type: "char_location"`

              default: char_location

            - `cited_text: string`

            - `document_index: number`

              minimum: 0

            - `document_title: string or null`

            - `end_char_index: number`

            - `file_id: string or null`

            - `start_char_index: number`

              minimum: 0

          - `CitationPageLocation object`

            - `type: "page_location"`

              default: page_location

            - `cited_text: string`

            - `document_index: number`

              minimum: 0

            - `document_title: string or null`

            - `end_page_number: number`

            - `file_id: string or null`

            - `start_page_number: number`

              minimum: 1

          - `CitationContentBlockLocation object`

            - `type: "content_block_location"`

              default: content_block_location

            - `cited_text: string`

              The full text of the cited block range, concatenated.

              Always equals the contents of `content[start_block_index:end_block_index]` joined together. The text block is the minimal citable unit; this field is never a substring of a single block. Not counted toward output tokens, and not counted toward input tokens when sent back in subsequent turns.

            - `document_index: number`

              minimum: 0

            - `document_title: string or null`

            - `end_block_index: number`

              Exclusive 0-based end index of the cited block range in the source's `content` array.

              Always greater than `start_block_index`; a single-block citation has `end_block_index = start_block_index + 1`.

            - `file_id: string or null`

            - `start_block_index: number`

              0-based index of the first cited block in the source's `content` array.

              minimum: 0

          - `CitationsWebSearchResultLocation object`

            - `type: "web_search_result_location"`

              default: web_search_result_location

            - `cited_text: string`

            - `encrypted_index: string`

            - `title: string or null`

              maxLength: 512

            - `url: string`

          - `CitationsSearchResultLocation object`

            - `type: "search_result_location"`

              default: search_result_location

            - `cited_text: string`

              The full text of the cited block range, concatenated.

              Always equals the contents of `content[start_block_index:end_block_index]` joined together. The text block is the minimal citable unit; this field is never a substring of a single block. Not counted toward output tokens, and not counted toward input tokens when sent back in subsequent turns.

            - `end_block_index: number`

              Exclusive 0-based end index of the cited block range in the source's `content` array.

              Always greater than `start_block_index`; a single-block citation has `end_block_index = start_block_index + 1`.

            - `search_result_index: number`

              0-based index of the cited search result among all `search_result` content blocks in the request, in the order they appear across messages and tool results.

              Counted separately from `document_index`; server-side web search results are not included in this count.

              minimum: 0

            - `source: string`

            - `start_block_index: number`

              0-based index of the first cited block in the source's `content` array.

              minimum: 0

            - `title: string or null`

        - `text: string`

      - `ThinkingBlock object`

        - `type: "thinking"`

          default: thinking

        - `signature: string`

          A value used to verify that this thinking block was generated by Claude when it is passed back to the API.

          This is an opaque field and should not be interpreted or parsed. When passing thinking blocks back to the API (required when using tools with extended thinking), pass them back exactly as received, with this field intact.

          See [extended thinking](https://platform.claude.com/docs/en/build-with-claude/extended-thinking?sdk=http) for details.

        - `thinking: string`

          The text of Claude's thinking process for this block.

      - `RedactedThinkingBlock object`

        - `type: "redacted_thinking"`

          default: redacted_thinking

        - `data: string`

          The contents of this redacted thinking block, returned when portions of the model's thinking were safety-redacted. This field is opaque and encrypted, with no readable content.

          Pass `redacted_thinking` blocks back to the API unchanged when continuing a multi-turn conversation.

          See [extended thinking](https://platform.claude.com/docs/en/build-with-claude/extended-thinking?sdk=http#redacted-thinking-blocks) for details.

      - `ToolUseBlock object`

        - `type: "tool_use"`

          default: tool_use

        - `id: string`

          pattern: ^[a-zA-Z0-9_-]+$

        - `caller: DirectCaller or ServerToolCaller or ServerToolCaller20260120`

          default: {"type":"direct"}

          - `DirectCaller object`

            Tool invocation directly from the model.

            - `type: "direct"`

          - `ServerToolCaller object`

            Tool invocation generated by a server-side tool.

            - `type: "code_execution_20250825"`

            - `tool_id: string`

              pattern: ^srvtoolu_[a-zA-Z0-9_]+$

          - `ServerToolCaller20260120 object`

            - `type: "code_execution_20260120"`

            - `tool_id: string`

              pattern: ^srvtoolu_[a-zA-Z0-9_]+$

        - `input: map[unknown]`

        - `name: string`

          minLength: 1

        - `toolset_name: optional string or null`

          For a toolset member tool_use, the toolset family.

          minLength: 1, maxLength: 64, pattern: ^[a-zA-Z0-9_-]+$

      - `ServerToolUseBlock object`

        - `type: "server_tool_use"`

          default: server_tool_use

        - `id: string`

          pattern: ^srvtoolu_[a-zA-Z0-9_]+$

        - `caller: DirectCaller or ServerToolCaller or ServerToolCaller20260120`

          default: {"type":"direct"}

          - `DirectCaller object`

            Tool invocation directly from the model.

          - `ServerToolCaller object`

            Tool invocation generated by a server-side tool.

          - `ServerToolCaller20260120 object`

        - `input: map[unknown]`

        - `name: "web_search" or "web_fetch" or "code_execution" or 4 more`

          - `"web_search"`

          - `"web_fetch"`

          - `"code_execution"`

          - `"bash_code_execution"`

          - `"text_editor_code_execution"`

          - `"tool_search_tool_regex"`

          - `"tool_search_tool_bm25"`

      - `WebSearchToolResultBlock object`

        - `type: "web_search_tool_result"`

          default: web_search_tool_result

        - `caller: DirectCaller or ServerToolCaller or ServerToolCaller20260120`

          default: {"type":"direct"}

          - `DirectCaller object`

            Tool invocation directly from the model.

          - `ServerToolCaller object`

            Tool invocation generated by a server-side tool.

          - `ServerToolCaller20260120 object`

        - `content: WebSearchToolResultBlockContent`

          - `WebSearchToolResultErrorObject object`

            - `type: "web_search_tool_result_error"`

              default: web_search_tool_result_error

            - `error_code: WebSearchToolResultErrorCode`

              - `"invalid_tool_input"`

              - `"unavailable"`

              - `"max_uses_exceeded"`

              - `"too_many_requests"`

              - `"query_too_long"`

              - `"request_too_large"`

          - `array of WebSearchResultBlock`

            - `type: "web_search_result"`

              default: web_search_result

            - `encrypted_content: string`

            - `page_age: string or null`

            - `title: string`

            - `url: string`

        - `tool_use_id: string`

          pattern: ^srvtoolu_[a-zA-Z0-9_]+$

      - `WebFetchToolResultBlock object`

        - `type: "web_fetch_tool_result"`

          default: web_fetch_tool_result

        - `caller: DirectCaller or ServerToolCaller or ServerToolCaller20260120`

          default: {"type":"direct"}

          - `DirectCaller object`

            Tool invocation directly from the model.

          - `ServerToolCaller object`

            Tool invocation generated by a server-side tool.

          - `ServerToolCaller20260120 object`

        - `content: WebFetchToolResultErrorBlock or WebFetchBlock`

          - `WebFetchToolResultErrorBlock object`

            - `type: "web_fetch_tool_result_error"`

              default: web_fetch_tool_result_error

            - `error_code: WebFetchToolResultErrorCode`

              - `"invalid_tool_input"`

              - `"url_too_long"`

              - `"url_not_allowed"`

              - `"url_not_in_prior_context"`

              - `"url_not_accessible"`

              - `"unsupported_content_type"`

              - `"too_many_requests"`

              - `"max_uses_exceeded"`

              - `"unavailable"`

              - `"content_too_large"`

          - `WebFetchBlock object`

            - `type: "web_fetch_result"`

              default: web_fetch_result

            - `content: DocumentBlock`

              - `type: "document"`

                default: document

              - `citations: CitationsConfig or null`

                Citation configuration for the document

                - `enabled: boolean`

                  default: false

              - `source: Base64PDFSource or PlainTextSource`

                - `Base64PDFSource object`

                  - `type: "base64"`

                  - `data: string`

                    format: byte

                  - `media_type: "application/pdf"`

                - `PlainTextSource object`

                  - `type: "text"`

                  - `data: string`

                  - `media_type: "text/plain"`

              - `title: string or null`

                The title of the document

            - `retrieved_at: string or null`

              ISO 8601 timestamp when the content was retrieved

            - `url: string`

              Fetched content URL

        - `tool_use_id: string`

          pattern: ^srvtoolu_[a-zA-Z0-9_]+$

      - `CodeExecutionToolResultBlock object`

        - `type: "code_execution_tool_result"`

          default: code_execution_tool_result

        - `content: CodeExecutionToolResultBlockContent`

          - `CodeExecutionToolResultErrorObject object`

            - `type: "code_execution_tool_result_error"`

              default: code_execution_tool_result_error

            - `error_code: CodeExecutionToolResultErrorCode`

              - `"invalid_tool_input"`

              - `"unavailable"`

              - `"too_many_requests"`

              - `"execution_time_exceeded"`

          - `CodeExecutionResultBlock object`

            - `type: "code_execution_result"`

              default: code_execution_result

            - `content: array of CodeExecutionOutputBlock`

              - `type: "code_execution_output"`

                default: code_execution_output

              - `file_id: string`

            - `return_code: number`

            - `stderr: string`

            - `stdout: string`

          - `EncryptedCodeExecutionResultBlock object`

            The output and exit code of Python code that Claude ran with the code execution tool, with standard output in encrypted form.

            The API returns this block in place of `code_execution_result` when the code called the web search tool.

            See the [programmatic tool calling guide](https://platform.claude.com/docs/en/agents-and-tools/tool-use/programmatic-tool-calling?sdk=http) to learn more about programmatic tool calling.

            - `type: "encrypted_code_execution_result"`

              default: encrypted_code_execution_result

            - `content: array of CodeExecutionOutputBlock`

              - `type: "code_execution_output"`

                default: code_execution_output

              - `file_id: string`

            - `encrypted_stdout: string`

            - `return_code: number`

            - `stderr: string`

        - `tool_use_id: string`

          pattern: ^srvtoolu_[a-zA-Z0-9_]+$

      - `BashCodeExecutionToolResultBlock object`

        - `type: "bash_code_execution_tool_result"`

          default: bash_code_execution_tool_result

        - `content: BashCodeExecutionToolResultErrorObject or BashCodeExecutionResultBlock`

          - `BashCodeExecutionToolResultErrorObject object`

            - `type: "bash_code_execution_tool_result_error"`

              default: bash_code_execution_tool_result_error

            - `error_code: BashCodeExecutionToolResultErrorCode`

              - `"invalid_tool_input"`

              - `"unavailable"`

              - `"too_many_requests"`

              - `"execution_time_exceeded"`

              - `"output_file_too_large"`

          - `BashCodeExecutionResultBlock object`

            - `type: "bash_code_execution_result"`

              default: bash_code_execution_result

            - `content: array of BashCodeExecutionOutputBlock`

              - `type: "bash_code_execution_output"`

                default: bash_code_execution_output

              - `file_id: string`

            - `return_code: number`

            - `stderr: string`

            - `stdout: string`

        - `tool_use_id: string`

          pattern: ^srvtoolu_[a-zA-Z0-9_]+$

      - `TextEditorCodeExecutionToolResultBlock object`

        - `type: "text_editor_code_execution_tool_result"`

          default: text_editor_code_execution_tool_result

        - `content: TextEditorCodeExecutionToolResultErrorObject or TextEditorCodeExecutionViewResultBlock or TextEditorCodeExecutionCreateResultBlock or TextEditorCodeExecutionStrReplaceResultBlock`

          - `TextEditorCodeExecutionToolResultErrorObject object`

            - `type: "text_editor_code_execution_tool_result_error"`

              default: text_editor_code_execution_tool_result_error

            - `error_code: TextEditorCodeExecutionToolResultErrorCode`

              - `"invalid_tool_input"`

              - `"unavailable"`

              - `"too_many_requests"`

              - `"execution_time_exceeded"`

              - `"file_not_found"`

            - `error_message: string or null`

          - `TextEditorCodeExecutionViewResultBlock object`

            - `type: "text_editor_code_execution_view_result"`

              default: text_editor_code_execution_view_result

            - `content: string`

            - `file_type: "text" or "image" or "pdf"`

              - `"text"`

              - `"image"`

              - `"pdf"`

            - `num_lines: number or null`

            - `start_line: number or null`

            - `total_lines: number or null`

          - `TextEditorCodeExecutionCreateResultBlock object`

            - `type: "text_editor_code_execution_create_result"`

              default: text_editor_code_execution_create_result

            - `is_file_update: boolean`

          - `TextEditorCodeExecutionStrReplaceResultBlock object`

            - `type: "text_editor_code_execution_str_replace_result"`

              default: text_editor_code_execution_str_replace_result

            - `lines: array of string or null`

            - `new_lines: number or null`

            - `new_start: number or null`

            - `old_lines: number or null`

            - `old_start: number or null`

        - `tool_use_id: string`

          pattern: ^srvtoolu_[a-zA-Z0-9_]+$

      - `ToolSearchToolResultBlock object`

        - `type: "tool_search_tool_result"`

          default: tool_search_tool_result

        - `content: ToolSearchToolResultErrorObject or ToolSearchToolSearchResultBlock`

          - `ToolSearchToolResultErrorObject object`

            - `type: "tool_search_tool_result_error"`

              default: tool_search_tool_result_error

            - `error_code: ToolSearchToolResultErrorCode`

              - `"invalid_tool_input"`

              - `"unavailable"`

              - `"too_many_requests"`

              - `"execution_time_exceeded"`

            - `error_message: string or null`

          - `ToolSearchToolSearchResultBlock object`

            - `type: "tool_search_tool_search_result"`

              default: tool_search_tool_search_result

            - `tool_references: array of ToolReferenceBlock`

              - `type: "tool_reference"`

                default: tool_reference

              - `tool_name: string`

                minLength: 1, maxLength: 256, pattern: ^[a-zA-Z0-9_-]{1,256}$

        - `tool_use_id: string`

          pattern: ^srvtoolu_[a-zA-Z0-9_]+$

      - `ContainerUploadBlock object`

        Response model for a file uploaded to the container.

        - `type: "container_upload"`

          default: container_upload

        - `file_id: string`

    - `diagnostics: Diagnostics or null`

      Request-level diagnostics. `null` when the request did not supply `diagnostics`, or when it did and no prompt-cache divergence was detected.

      - `cache_miss_reason: CacheMissReason or null`

        Explains why the prompt cache could not fully reuse the prefix from the request identified by `diagnostics.previous_message_id`. `null` means diagnosis is still pending — the response was serialized before the background comparison completed.

        - `CacheMissModelChanged object`

          A `cache_miss_reason` for a request whose `model` or `speed` differs from the previous request's.

          See the [cache diagnostics guide](https://platform.claude.com/docs/en/build-with-claude/cache-diagnostics?sdk=http#cache-miss-reason-types) to learn what to change for each reason.

          - `type: "model_changed"`

            default: model_changed

          - `cache_missed_input_tokens: number`

            Approximate number of input tokens that would have been read from cache had the prefix matched the previous request.

        - `CacheMissSystemChanged object`

          A `cache_miss_reason` for a request whose `system` differs from the previous request's.

          See the [cache diagnostics guide](https://platform.claude.com/docs/en/build-with-claude/cache-diagnostics?sdk=http#cache-miss-reason-types) to learn what to change for each reason.

          - `type: "system_changed"`

            default: system_changed

          - `cache_missed_input_tokens: number`

            Approximate number of input tokens that would have been read from cache had the prefix matched the previous request.

        - `CacheMissToolsChanged object`

          A `cache_miss_reason` for a request whose `tools` differ from the previous request's, for example because tools were added, removed, or reordered.

          See the [cache diagnostics guide](https://platform.claude.com/docs/en/build-with-claude/cache-diagnostics?sdk=http#cache-miss-reason-types) to learn what to change for each reason.

          - `type: "tools_changed"`

            default: tools_changed

          - `cache_missed_input_tokens: number`

            Approximate number of input tokens that would have been read from cache had the prefix matched the previous request.

        - `CacheMissMessagesChanged object`

          A `cache_miss_reason` for a request whose `messages` differ from the previous request's in an earlier entry, instead of only having entries appended. The `model`, `system`, and `tools` match.

          See the [cache diagnostics guide](https://platform.claude.com/docs/en/build-with-claude/cache-diagnostics?sdk=http#cache-miss-reason-types) to learn what to change for each reason.

          - `type: "messages_changed"`

            default: messages_changed

          - `cache_missed_input_tokens: number`

            Approximate number of input tokens that would have been read from cache had the prefix matched the previous request.

        - `CacheMissPreviousMessageNotFound object`

          A `cache_miss_reason` for when the API doesn't have a stored record of the request that `diagnostics.previous_message_id` references.

          This doesn't mean that this request changed.

          See the [cache diagnostics guide](https://platform.claude.com/docs/en/build-with-claude/cache-diagnostics?sdk=http#cache-miss-reason-types) to learn what to change for each reason.

          - `type: "previous_message_not_found"`

            default: previous_message_not_found

        - `CacheMissUnavailable object`

          A `cache_miss_reason` for when the API can't give a diagnosis. The request itself was processed normally.

          This includes a request whose `model`, `system`, and `tools` match the previous request's but whose other prompt-affecting parameters, such as `thinking` or `tool_choice`, differ.

          See the [cache diagnostics guide](https://platform.claude.com/docs/en/build-with-claude/cache-diagnostics?sdk=http#cache-miss-reason-types) to learn what to change for each reason.

          - `type: "unavailable"`

            default: unavailable

    - `model: Model`

      The model that will complete your prompt.

      See [models](https://docs.anthropic.com/en/docs/models-overview) for additional details and options.

      - `"claude-opus-5-6"`

        Powerful intelligence for coding, knowledge work, and long-running agents

      - `"claude-sonnet-5-6"`

        Efficient model for coding and agents

      - `"claude-fable-5-2"`

        Built for the most ambitious work in coding, enterprise workflows, and the sciences

      - `"claude-mythos-5-2"`

        Built for the most demanding cybersecurity and life sciences research, available through verification programs

      - `"claude-haiku-5-5"`

        Fastest model for high-volume, real-time tasks

      - `"claude-sonnet-5-5"`

        Efficient model for coding and agents

      - `"claude-fable-5-1"`

        Frontier intelligence for ambitious tasks across coding, scientific discovery, and enterprise workflows

      - `"claude-opus-5-5"`

        Powerful intelligence for coding, knowledge work, and long-running agents

      - `"claude-mythos-5-1"`

        Our most capable model for cybersecurity and biology research, available through trusted access programs

      - `"claude-sonnet-5"`

        Efficient model for coding and agents

      - `"claude-fable-5"`

        Next generation of intelligence for the hardest knowledge work and coding problems

      - `"claude-mythos-5"`

        Most capable model for cybersecurity and biology research

      - `"claude-opus-5"`

        Powerful intelligence for long-running agents and coding

      - `"claude-opus-4-8"`

        Powerful intelligence for long-running agents and coding

      - `"claude-opus-4-7"`

        Powerful intelligence for long-running agents and coding

      - `"claude-opus-4-6"`

        Powerful intelligence for long-running agents and coding

      - `"claude-sonnet-4-6"`

        Best combination of speed and intelligence

      - `"claude-haiku-4-5"`

      - `"claude-haiku-4-5-20251001"`

      - `"claude-opus-4-5"`

        **Deprecated**: Will reach end-of-life on January 22, 2027. Please migrate to claude-opus-5-5. Visit https://docs.anthropic.com/en/docs/resources/model-deprecations for more information.

        Powerful intelligence for long-running agents and coding

      - `"claude-opus-4-5-20251101"`

        **Deprecated**: Will reach end-of-life on January 22, 2027. Please migrate to claude-opus-5-5. Visit https://docs.anthropic.com/en/docs/resources/model-deprecations for more information.

        Powerful intelligence for long-running agents and coding

      - `string`

    - `role: "assistant"`

      Conversational role of the generated message.

      This will always be `"assistant"`.

      default: assistant

    - `stop_details: RefusalStopDetails or null`

      Structured information about why model output stopped.

      This is `null` when the `stop_reason` has no additional detail to report.

      - `type: "refusal"`

        default: refusal

      - `category: "cyber" or "bio" or "frontier_llm" or 3 more or null`

        The policy category that triggered the refusal.

        `null` when the refusal doesn't map to a named category.

        - `"cyber"`

          The request could enable cyber harm, such as malware or exploit development. Benign cybersecurity work can also trigger this category.

        - `"bio"`

          The request could enable biological harm, such as dangerous lab methods. Beneficial life sciences work can also trigger this category.

        - `"frontier_llm"`

          The request may involve work that could speed up frontier AI development. Adjacent AI research work can also trigger this category.

        - `"reasoning_extraction"`

          The request asks the model to reproduce its internal reasoning in the response text. To get reasoning in a structured form instead, use [adaptive thinking](https://platform.claude.com/docs/en/build-with-claude/adaptive-thinking?sdk=http).

        - `"general_harms"`

          The request could be related to an area that was determined as harmful. Benign work might sometimes trigger this category.

        - `"cryptanalysis"`

          The request could help with research aimed at breaking widely used cryptography deployed in real-world systems, including legacy or deprecated schemes, or at solving the math problems that this cryptography relies on. Benign math and cybersecurity work can also trigger this category.

      - `explanation: string or null`

        Human-readable explanation of the refusal.

        This text is not guaranteed to be stable. `null` when no explanation is available for the category.

    - `stop_reason: StopReason or null`

      The reason the response stopped.

      Possible values:

      * `"end_turn"`: The model reached a natural stopping point.
      * `"max_tokens"`: The response reached your `max_tokens` limit or the model's maximum.
      * `"stop_sequence"`: The model generated one of your `stop_sequences`.
      * `"tool_use"`: The model called one or more tools.
      * `"pause_turn"`: The API paused a long-running turn. To continue, send the response back as-is in another request.
      * `"refusal"`: Streaming classifiers intervened to handle a possible policy violation.
      * `"model_context_window_exceeded"`: The model reached its context window limit.
      * `"schema_enforcement_failed"`: The model's output didn't match the schema of your output format or strict tool. Discard the response, and don't run its tool calls.

      This value is null only in the `message_start` event of a streaming response.

      - `"end_turn"`

      - `"max_tokens"`

      - `"stop_sequence"`

      - `"tool_use"`

      - `"pause_turn"`

      - `"refusal"`

      - `"model_context_window_exceeded"`

      - `"schema_enforcement_failed"`

    - `stop_sequence: string or null`

      Which custom stop sequence was generated, if any.

      This value will be a non-null string if one of your custom stop sequences was generated.

    - `usage: Usage`

      Billing and rate-limit usage.

      Anthropic's API bills and rate-limits by token counts, as tokens represent the underlying cost to our systems.

      Under the hood, the API transforms requests into a format suitable for the model. The model's output then goes through a parsing stage before becoming an API response. As a result, the token counts in `usage` will not match one-to-one with the exact visible content of an API request or response.

      For example, `output_tokens` will be non-zero, even for an empty string response from Claude.

      Total input tokens in a request is the summation of `input_tokens`, `cache_creation_input_tokens`, and `cache_read_input_tokens`.

      - `cache_creation: CacheCreation or null`

        Breakdown of cached tokens by TTL

        - `ephemeral_1h_input_tokens: number`

          The number of input tokens used to create the 1 hour cache entry.

          default: 0, minimum: 0

        - `ephemeral_5m_input_tokens: number`

          The number of input tokens used to create the 5 minute cache entry.

          default: 0, minimum: 0

      - `cache_creation_input_tokens: number or null`

        The number of input tokens used to create the cache entry.

        minimum: 0

      - `cache_read_input_tokens: number or null`

        The number of input tokens read from the cache.

        minimum: 0

      - `inference_geo: string or null`

        The geographic region where inference was performed for this request.

      - `input_tokens: number`

        The number of input tokens which were used.

        minimum: 0

      - `output_tokens: number`

        The number of output tokens which were used.

        minimum: 0

      - `output_tokens_details: OutputTokensDetails or null`

        Breakdown of output tokens by category.

        `output_tokens` remains the inclusive, authoritative total used for billing.
        This object provides a read-only decomposition for observability — for example,
        how many of the billed output tokens were spent on internal reasoning that may
        have been summarized before being returned to you.

        - `thinking_tokens: number`

          Number of output tokens the model generated as internal reasoning, including
          the thinking-block delimiter tokens.

          Reflects the raw reasoning the model produced, not the (possibly shorter)
          summarized thinking text returned in the response body. It may differ from the model's exact
          generation count by a small number of tokens. Always ≤ `output_tokens`;
          `output_tokens - thinking_tokens` approximates the non-reasoning output.

          default: 0, minimum: 0

      - `server_tool_use: ServerToolUsage or null`

        The number of server tool requests.

        - `web_fetch_requests: number`

          The number of web fetch tool requests.

          default: 0, minimum: 0

        - `web_search_requests: number`

          The number of web search tool requests.

          default: 0, minimum: 0

      - `service_tier: "standard" or "priority" or "batch" or null`

        If the request used the priority, standard, or batch tier.

        - `"standard"`

        - `"priority"`

        - `"batch"`

      - `speed: "standard" or "fast" or null`

        The inference speed mode used for this request.

        - `"standard"`

        - `"fast"`