---
title: Cancel a Message Batch
url: https://platform.claude.com/docs/en/api/messages/batches/cancel
---

# Cancel a Message Batch

**POST** `/v1/messages/batches/{message_batch_id}/cancel`

Batches may be canceled any time before processing ends. Once cancellation is initiated, the batch enters a `canceling` state, at which time the system may complete any in-progress, non-interruptible requests before finalizing cancellation.

The number of canceled requests is specified in `request_counts`. To determine which requests were canceled, check the individual results within the batch. Note that cancellation may not result in any canceled requests if they were non-interruptible.

Learn more about the Message Batches API in our [user guide](https://platform.claude.com/docs/en/build-with-claude/batch-processing?sdk=http)

## Path parameters

- `message_batch_id: string`

  ID of the Message Batch.

## Headers

- `"anthropic-version": optional string`

  The version of the Claude API you want to use.

  Read more about versioning and our version history [here](https://platform.claude.com/docs/en/api/versioning?sdk=http).

- `"anthropic-workspace-id": optional string`

  Optional header to select the Workspace for this request. The value is a Workspace ID (for example, `wrkspc_011CZkZaBF1tNoB5wlCeusgy`).

  Only needed for credentials that can act on more than one Workspace. A credential that belongs to a specific Workspace may omit it; if sent, it must match that Workspace.

## Returns

- `MessageBatch object`

  - `type: "message_batch"`

    Object type.

    For Message Batches, this is always `"message_batch"`.

    default: message_batch

  - `id: string`

    Unique object identifier.

    The format and length of IDs may change over time.

  - `archived_at: string or null`

    RFC 3339 datetime string representing the time at which the Message Batch was archived and its results became unavailable.

    format: date-time

  - `cancel_initiated_at: string or null`

    RFC 3339 datetime string representing the time at which cancellation was initiated for the Message Batch. Specified only if cancellation was initiated.

    format: date-time

  - `created_at: string`

    RFC 3339 datetime string representing the time at which the Message Batch was created.

    format: date-time

  - `ended_at: string or null`

    RFC 3339 datetime string representing the time at which processing for the Message Batch ended. Specified only once processing ends.

    Processing ends when every request in a Message Batch has either succeeded, errored, canceled, or expired.

    format: date-time

  - `expires_at: string`

    RFC 3339 datetime string representing the time at which the Message Batch will expire and end processing, which is 24 hours after creation.

    format: date-time

  - `processing_status: "in_progress" or "canceling" or "ended"`

    Processing status of the Message Batch.

    - `"in_progress"`

    - `"canceling"`

    - `"ended"`

  - `request_counts: MessageBatchRequestCounts`

    Tallies requests within the Message Batch, categorized by their status.

    Requests start as `processing` and move to one of the other statuses only once processing of the entire batch ends. The sum of all values always matches the total number of requests in the batch.

    - `canceled: number`

      Number of requests in the Message Batch that have been canceled.

      This is zero until processing of the entire Message Batch has ended.

      default: 0

    - `errored: number`

      Number of requests in the Message Batch that encountered an error.

      This is zero until processing of the entire Message Batch has ended.

      default: 0

    - `expired: number`

      Number of requests in the Message Batch that have expired.

      This is zero until processing of the entire Message Batch has ended.

      default: 0

    - `processing: number`

      Number of requests in the Message Batch that are processing.

      default: 0

    - `succeeded: number`

      Number of requests in the Message Batch that have completed successfully.

      This is zero until processing of the entire Message Batch has ended.

      default: 0

  - `results_url: string or null`

    URL to a `.jsonl` file containing the results of the Message Batch requests. Specified only once processing ends.

    Results in the file are not guaranteed to be in the same order as requests. Use the `custom_id` field to match results to requests.

## Errors

Any method can also return the general [HTTP errors](https://platform.claude.com/docs/en/api/errors?sdk=http).

Each code below is the value of `error.details.error_code` in the response body.

- `claude_code_key_creator_not_member` (HTTP status 400)

  The API key belongs to the Claude Code workspace, and the user who created it is no longer a member of the organization or of that workspace.

- `organization_on_hold` (HTTP status 400)

  Anthropic has disabled the organization for trust and safety reasons. An organization disabled for any other reason, such as billing, does not get this code. `appeal_url`, when present, is where the organization can appeal.

## Example

```bash
curl https://api.anthropic.com/v1/messages/batches/$MESSAGE_BATCH_ID/cancel \
    -X POST \
    -H 'Content-Length: 0' \
    -H 'anthropic-version: 2026-10-21' \
    -H "Authorization: Bearer $ANTHROPIC_API_KEY"
```

### Response (200)

```json
{
  "id": "msgbatch_013Zva2CMHLNnXjNJJKqJ2EF",
  "archived_at": "2024-08-20T18:37:24.100435Z",
  "cancel_initiated_at": "2024-08-20T18:37:24.100435Z",
  "created_at": "2024-08-20T18:37:24.100435Z",
  "ended_at": "2024-08-20T18:37:24.100435Z",
  "expires_at": "2024-08-20T18:37:24.100435Z",
  "processing_status": "in_progress",
  "request_counts": {
    "canceled": 10,
    "errored": 30,
    "expired": 10,
    "processing": 100,
    "succeeded": 50
  },
  "results_url": "https://api.anthropic.com/v1/messages/batches/msgbatch_013Zva2CMHLNnXjNJJKqJ2EF/results",
  "type": "message_batch"
}
```

## Example (Claude Platform on AWS)

```bash
curl https://aws-external-anthropic.$AWS_REGION.api.aws/v1/messages/batches/$MESSAGE_BATCH_ID/cancel \
    -X POST \
    -H 'anthropic-version: 2026-10-21' \
    --aws-sigv4 "aws:amz:$AWS_REGION:aws-external-anthropic" \
    --user "$AWS_ACCESS_KEY_ID:$AWS_SECRET_ACCESS_KEY" \
    -H "x-amz-security-token: $AWS_SESSION_TOKEN" \
    -H "anthropic-workspace-id: $ANTHROPIC_AWS_WORKSPACE_ID"
```

## Example (Google Cloud, Anthropic managed)

```bash
curl https://claude.googleapis.com/v1/projects/$ANTHROPIC_GOOGLE_CLOUD_PROJECT/locations/global/workspaces/$ANTHROPIC_GOOGLE_CLOUD_WORKSPACE_ID/invoke/v1/messages/batches/$MESSAGE_BATCH_ID/cancel \
    -X POST \
    -H 'Content-Length: 0' \
    -H 'anthropic-version: 2026-10-21' \
    -H "Authorization: Bearer $(gcloud auth application-default print-access-token)"
```