---
title: Count tokens in a Message
url: https://platform.claude.com/docs/en/api/messages/count_tokens
---

# Count tokens in a Message

**POST** `/v1/messages/count_tokens`

Count the number of tokens in a Message.

The Token Count API can be used to count the number of tokens in a Message, including tools, images, and documents, without creating it.

Learn more about token counting in our [user guide](https://platform.claude.com/docs/en/build-with-claude/token-counting?sdk=http)

## Headers

- `"anthropic-version": optional string`

  The version of the Claude API you want to use.

  Read more about versioning and our version history [here](https://platform.claude.com/docs/en/api/versioning?sdk=http).

- `"anthropic-user-profile-id": optional string`

  The user profile ID to attribute this request to. Use when acting on behalf of a party other than your organization.

- `"anthropic-workspace-id": optional string`

  Optional header to select the Workspace for this request. The value is a Workspace ID (for example, `wrkspc_011CZkZaBF1tNoB5wlCeusgy`).

  Only needed for credentials that can act on more than one Workspace. A credential that belongs to a specific Workspace may omit it; if sent, it must match that Workspace.

## Body parameters

- `messages: array of MessageParam`

  Input messages.

  Our models are trained to operate on alternating `user` and `assistant` conversational turns. When creating a new `Message`, you specify the prior conversational turns with the `messages` parameter, and the model then generates the next `Message` in the conversation. Consecutive `user` or `assistant` turns in your request will be combined into a single turn.

  Each input message must be an object with a `role` and `content`. You can specify a single `user`-role message, or you can include multiple `user` and `assistant` messages.

  If the final message uses the `assistant` role, the response content will continue immediately from the content in that message. This can be used to constrain part of the model's response. This is called prefill. On models that don't support prefill, creating a message that ends with a partial `assistant` response returns a 400 error. See [Prefill not supported](https://platform.claude.com/docs/en/api/errors?sdk=http#prefill-not-supported).

  Example with a single `user` message:

  ```json
  [{"role": "user", "content": "Hello, Claude"}]
  ```

  Example with multiple conversational turns:

  ```json
  [
    {"role": "user", "content": "Hello there."},
    {"role": "assistant", "content": "Hi, I'm Claude. How can I help you?"},
    {"role": "user", "content": "Can you explain LLMs in plain English?"},
  ]
  ```

  Example with a partially-filled response from Claude, for models that support prefill:

  ```json
  [
    {"role": "user", "content": "What's the Greek name for Sun? (A) Sol (B) Helios (C) Sun"},
    {"role": "assistant", "content": "The best answer is ("},
  ]
  ```

  Each input message `content` may be either a single `string` or an array of content blocks, where each block has a specific `type`. Using a `string` for `content` is shorthand for an array of one content block of type `"text"`. The following input messages are equivalent:

  ```json
  {"role": "user", "content": "Hello, Claude"}
  ```

  ```json
  {"role": "user", "content": [{"type": "text", "text": "Hello, Claude"}]}
  ```

  See [input examples](https://platform.claude.com/docs/en/build-with-claude/working-with-messages?sdk=http).

  Note that if you want to include a [system prompt](https://platform.claude.com/docs/en/build-with-claude/prompt-engineering/claude-prompting-best-practices?sdk=http#give-claude-a-role), you can use the top-level `system` parameter.

  There is a limit of 100,000 messages in a single request.

  - `UserMessageParam object`

    - `content: MessageContentParam`

      - `string`

      - `array of ContentBlockParam`

        - `TextBlockParam object`

          - `type: "text"`

          - `text: string`

            minLength: 1

          - `cache_control: optional CacheControlEphemeral or null`

            Create a cache control breakpoint at this content block.

            - `type: "ephemeral"`

            - `ttl: optional "5m" or "1h"`

              The time-to-live for the cache control breakpoint.

              This may be one the following values:

              - `5m`: 5 minutes
              - `1h`: 1 hour

              Defaults to `5m`. See [prompt caching pricing](https://platform.claude.com/docs/en/build-with-claude/prompt-caching?sdk=http) for details.

              - `"5m"`

              - `"1h"`

          - `citations: optional array of TextCitationParam or null`

            - `CitationCharLocationParam object`

              - `type: "char_location"`

              - `cited_text: string`

              - `document_index: number`

                minimum: 0

              - `document_title: string or null`

                minLength: 1, maxLength: 500

              - `end_char_index: number`

              - `start_char_index: number`

                minimum: 0

            - `CitationPageLocationParam object`

              - `type: "page_location"`

              - `cited_text: string`

              - `document_index: number`

                minimum: 0

              - `document_title: string or null`

                minLength: 1, maxLength: 500

              - `end_page_number: number`

              - `start_page_number: number`

                minimum: 1

            - `CitationContentBlockLocationParam object`

              - `type: "content_block_location"`

              - `cited_text: string`

                The full text of the cited block range, concatenated.

                Always equals the contents of `content[start_block_index:end_block_index]` joined together. The text block is the minimal citable unit; this field is never a substring of a single block. Not counted toward output tokens, and not counted toward input tokens when sent back in subsequent turns.

              - `document_index: number`

                minimum: 0

              - `document_title: string or null`

                minLength: 1, maxLength: 500

              - `end_block_index: number`

                Exclusive 0-based end index of the cited block range in the source's `content` array.

                Always greater than `start_block_index`; a single-block citation has `end_block_index = start_block_index + 1`.

              - `start_block_index: number`

                0-based index of the first cited block in the source's `content` array.

                minimum: 0

            - `CitationWebSearchResultLocationParam object`

              - `type: "web_search_result_location"`

              - `cited_text: string`

              - `encrypted_index: string`

              - `title: string or null`

                minLength: 1, maxLength: 512

              - `url: string`

                minLength: 1

            - `CitationSearchResultLocationParam object`

              - `type: "search_result_location"`

              - `cited_text: string`

                The full text of the cited block range, concatenated.

                Always equals the contents of `content[start_block_index:end_block_index]` joined together. The text block is the minimal citable unit; this field is never a substring of a single block. Not counted toward output tokens, and not counted toward input tokens when sent back in subsequent turns.

              - `end_block_index: number`

                Exclusive 0-based end index of the cited block range in the source's `content` array.

                Always greater than `start_block_index`; a single-block citation has `end_block_index = start_block_index + 1`.

              - `search_result_index: number`

                0-based index of the cited search result among all `search_result` content blocks in the request, in the order they appear across messages and tool results.

                Counted separately from `document_index`; server-side web search results are not included in this count.

                minimum: 0

              - `source: string`

              - `start_block_index: number`

                0-based index of the first cited block in the source's `content` array.

                minimum: 0

              - `title: string or null`

        - `ImageBlockParam object`

          - `type: "image"`

          - `source: Base64ImageSource or URLImageSource or FileImageSource`

            - `Base64ImageSource object`

              - `type: "base64"`

              - `data: string`

                format: byte

              - `media_type: "image/jpeg" or "image/png" or "image/gif" or "image/webp"`

                - `"image/jpeg"`

                - `"image/png"`

                - `"image/gif"`

                - `"image/webp"`

            - `URLImageSource object`

              - `type: "url"`

              - `url: string`

            - `FileImageSource object`

              - `type: "file"`

              - `file_id: string`

          - `cache_control: optional CacheControlEphemeral or null`

            Create a cache control breakpoint at this content block.

          - `transformations: optional ImageTransformationsParam or null`

            Configures the transformations the server applies to this image before the model observes it. Each key names a condition the server transforms images for; its value selects the transformation applied. Omitted keys keep their default behavior, and an empty object is equivalent to omitting the field.

            - `oversized_image: optional "downsize" or "error"`

              What the server does when this image exceeds the model's maximum image size. `"downsize"` (the default) scales the image down to fit, which changes the dimensions the model observes without telling you. `"error"` instead rejects the request with a 400 error naming the image's dimensions and the largest dimensions that fit, so you can scale the image deliberately — your image is never silently scaled down.

              - `"downsize"`

              - `"error"`

        - `DocumentBlockParam object`

          - `type: "document"`

          - `source: Base64PDFSource or PlainTextSource or ContentBlockSource or 2 more`

            - `Base64PDFSource object`

              - `type: "base64"`

              - `data: string`

                format: byte

              - `media_type: "application/pdf"`

            - `PlainTextSource object`

              - `type: "text"`

              - `data: string`

              - `media_type: "text/plain"`

            - `ContentBlockSource object`

              - `type: "content"`

              - `content: string or array of ContentBlockSourceContent`

                - `string`

                - `ContentBlockSourceContent = array of ContentBlockSourceContent`

                  - `TextBlockParam object`

                  - `ImageBlockParam object`

            - `URLPDFSource object`

              - `type: "url"`

              - `url: string`

            - `FileDocumentSource object`

              - `type: "file"`

              - `file_id: string`

          - `cache_control: optional CacheControlEphemeral or null`

            Create a cache control breakpoint at this content block.

          - `citations: optional CitationsConfigParam or null`

            - `enabled: optional boolean`

          - `context: optional string or null`

            minLength: 1

          - `title: optional string or null`

            minLength: 1, maxLength: 500

        - `SearchResultBlockParam object`

          - `type: "search_result"`

          - `content: array of TextBlockParam`

            - `type: "text"`

            - `text: string`

              minLength: 1

            - `cache_control: optional CacheControlEphemeral or null`

              Create a cache control breakpoint at this content block.

            - `citations: optional array of TextCitationParam or null`

          - `source: string`

          - `title: string`

          - `cache_control: optional CacheControlEphemeral or null`

            Create a cache control breakpoint at this content block.

          - `citations: optional CitationsConfigParam`

        - `ThinkingBlockParam object`

          - `type: "thinking"`

          - `signature: string`

            The `signature` value of this thinking block, exactly as returned by the API in a previous response. Used to verify that the block was generated by Claude.

            Thinking blocks must be passed back unmodified and in their original order; a modified block results in a 400 `invalid_request_error`.

          - `thinking: string`

            The `thinking` text of this block as returned by the API.

        - `RedactedThinkingBlockParam object`

          - `type: "redacted_thinking"`

          - `data: string`

            The `data` value of this redacted thinking block, exactly as returned by the API in a previous response. Opaque and encrypted; pass it back unchanged.

        - `ToolUseBlockParam object`

          - `type: "tool_use"`

          - `id: string`

            pattern: ^[a-zA-Z0-9_-]+$

          - `input: map[unknown]`

          - `name: string`

            minLength: 1, maxLength: 200

          - `cache_control: optional CacheControlEphemeral or null`

            Create a cache control breakpoint at this content block.

          - `caller: optional DirectCaller or ServerToolCaller or ServerToolCaller20260120`

            - `DirectCaller object`

              Tool invocation directly from the model.

              - `type: "direct"`

            - `ServerToolCaller object`

              Tool invocation generated by a server-side tool.

              - `type: "code_execution_20250825"`

              - `tool_id: string`

                pattern: ^srvtoolu_[a-zA-Z0-9_]+$

            - `ServerToolCaller20260120 object`

              - `type: "code_execution_20260120"`

              - `tool_id: string`

                pattern: ^srvtoolu_[a-zA-Z0-9_]+$

          - `toolset_name: optional string or null`

            For a toolset member tool_use, the toolset family this member belongs to.

            minLength: 1, maxLength: 64, pattern: ^[a-zA-Z0-9_-]+$

        - `ToolResultBlockParam object`

          - `type: "tool_result"`

          - `tool_use_id: string`

            pattern: ^[a-zA-Z0-9_-]+$

          - `cache_control: optional CacheControlEphemeral or null`

            Create a cache control breakpoint at this content block.

          - `content: optional string or array of TextBlockParam or ImageBlockParam or SearchResultBlockParam or 3 more`

            - `string`

            - `array of TextBlockParam or ImageBlockParam or SearchResultBlockParam or 3 more`

              - `TextBlockParam object`

              - `ImageBlockParam object`

              - `SearchResultBlockParam object`

              - `DocumentBlockParam object`

              - `ToolReferenceBlockParam object`

                Tool reference block that can be included in tool_result content.

                - `type: "tool_reference"`

                - `tool_name: string`

                  minLength: 1, maxLength: 256, pattern: ^[a-zA-Z0-9_-]{1,256}$

                - `cache_control: optional CacheControlEphemeral or null`

                  Create a cache control breakpoint at this content block.

              - `BrowserStateBlockParam object`

                The caller's browser state after a browser toolset member call —
                the full inventory of open tabs, which tab is active, and any side
                effects (tabs opened, download state changes) the call produced.

                At most one per `tool_result`, only on a non-error result answering a
                browser toolset member `tool_use`. The server renders the
                model-visible text from it; the model never sees the raw fields.

                - `type: "browser_state"`

                - `tabs: array of BrowserStateTabEntry`

                  All tabs open in the browser after this call — the full inventory, not a delta. May be empty. Whenever non-empty, exactly one entry carries `active: true`.

                  maxItems: 100

                  - `tab_id: string`

                    The caller-assigned identifier for this tab, unique within the inventory.

                    minLength: 1, maxLength: 4096, pattern: ^[^\x00-\x1f\x7f-\x9f\u2028\u2029]*$

                  - `title: string`

                    The title of the page the tab is showing. May be empty.

                    maxLength: 4096, pattern: ^[^\x00-\x1f\x7f-\x9f\u2028\u2029]*$

                  - `url: string`

                    The URL of the page the tab is showing. May be empty.

                    maxLength: 4096, pattern: ^[^\x00-\x1f\x7f-\x9f\u2028\u2029]*$

                  - `active: optional boolean`

                    Whether this tab is the active tab after this call. Whenever `tabs` is non-empty, exactly one entry is marked `active: true`.

                - `cache_control: optional CacheControlEphemeral or null`

                  Create a cache control breakpoint at this content block.

                - `state_changes: optional array of BrowserStateChange or null`

                  Tabs opened and download state changes during this call. "Nothing to report" is expressed by omitting the field, never by an empty list.

                  minItems: 1, maxItems: 200

                  - `BrowserStateChangeTabOpened object`

                    A tab this call's execution opened that remains open at its end —
                    the creation delta of the `tabs` inventory, not an event log.

                    Carries only the `tab_id`; the tab's `title` and `url` live on its
                    `tabs` entry, which must include the same `tab_id`. A tab opened
                    during a failed call gets no deferred `tab_opened`; it simply appears
                    in the next result's `tabs` inventory.

                    - `type: "tab_opened"`

                    - `tab_id: string`

                      The `tab_id` of the opened tab, present in `tabs`.

                      minLength: 1, maxLength: 4096, pattern: ^[^\x00-\x1f\x7f-\x9f\u2028\u2029]*$

                  - `BrowserStateChangeDownloadStarted object`

                    A file download that started during this call.

                    - `type: "download_started"`

                    - `download_id: string`

                      The caller-assigned identifier for this download, stable across the state changes reporting it.

                      minLength: 1, maxLength: 4096, pattern: ^[^\x00-\x1f\x7f-\x9f\u2028\u2029]*$

                    - `url: string`

                      The final post-redirect URL the download was served from.

                      maxLength: 4096, pattern: ^[^\x00-\x1f\x7f-\x9f\u2028\u2029]*$

                  - `BrowserStateChangeDownloadCompleted object`

                    A file download that finished during this call, reported with the
                    same `download_id` as its `download_started` — or without a prior
                    `download_started`, when the download finished during the call that
                    started it (at most one state change per `download_id` per result).

                    - `type: "download_completed"`

                    - `download_id: string`

                      The caller-assigned identifier for this download, stable across the state changes reporting it.

                      minLength: 1, maxLength: 4096, pattern: ^[^\x00-\x1f\x7f-\x9f\u2028\u2029]*$

                    - `url: string`

                      The final post-redirect URL the download was served from.

                      maxLength: 4096, pattern: ^[^\x00-\x1f\x7f-\x9f\u2028\u2029]*$

                    - `path: optional string or null`

                      Where the executor saved the file, on the executor's filesystem. Only included when another tool in the same environment can read the file at that path.

                      maxLength: 4096, pattern: ^[^\x00-\x1f\x7f-\x9f\u2028\u2029]*$

                    - `size_bytes: optional number or null`

                      The completed download's size.

                      minimum: 0

                  - `BrowserStateChangeDownloadFailed object`

                    A file download that failed — or was cancelled — during this call.

                    - `type: "download_failed"`

                    - `download_id: string`

                      The caller-assigned identifier for this download, stable across the state changes reporting it.

                      minLength: 1, maxLength: 4096, pattern: ^[^\x00-\x1f\x7f-\x9f\u2028\u2029]*$

                    - `url: string`

                      The final post-redirect URL the download was served from.

                      maxLength: 4096, pattern: ^[^\x00-\x1f\x7f-\x9f\u2028\u2029]*$

                    - `error: optional string or null`

                      The failure or cancellation detail, when known.

                      maxLength: 4096, pattern: ^[^\x00-\x1f\x7f-\x9f\u2028\u2029]*$

          - `is_error: optional boolean`

          - `status: optional "running" or "completed" or "failed"`

            The state of the tool call after this result. `running` keeps the call open, so that later `user` messages can send more results for it. `running` works only for a call to a custom tool that the request defines, and only when the model made that call directly, not from code execution. The request must then declare the `wait_20261101` tool. `completed` and `failed` end the call, and `failed` means the same as `is_error: true`. `status` and `is_error` cannot be sent together. Without `status`, the call ends as `failed` if `is_error` is true, and as `completed` otherwise.

            - `"running"`

            - `"completed"`

            - `"failed"`

          - `toolset_name: optional string or null`

            For a toolset member tool_result, the toolset family of the paired tool_use.

            minLength: 1, maxLength: 64, pattern: ^[a-zA-Z0-9_-]+$

        - `ServerToolUseBlockParam object`

          - `type: "server_tool_use"`

          - `id: string`

            pattern: ^srvtoolu_[a-zA-Z0-9_]+$

          - `input: map[unknown]`

          - `name: "web_search" or "web_fetch" or "code_execution" or 4 more`

            - `"web_search"`

            - `"web_fetch"`

            - `"code_execution"`

            - `"bash_code_execution"`

            - `"text_editor_code_execution"`

            - `"tool_search_tool_regex"`

            - `"tool_search_tool_bm25"`

          - `cache_control: optional CacheControlEphemeral or null`

            Create a cache control breakpoint at this content block.

          - `caller: optional DirectCaller or ServerToolCaller or ServerToolCaller20260120`

            - `DirectCaller object`

              Tool invocation directly from the model.

            - `ServerToolCaller object`

              Tool invocation generated by a server-side tool.

            - `ServerToolCaller20260120 object`

        - `WebSearchToolResultBlockParam object`

          - `type: "web_search_tool_result"`

          - `content: WebSearchToolResultBlockParamContent`

            - `WebSearchToolResultBlockItem = array of WebSearchResultBlockParam`

              - `type: "web_search_result"`

              - `encrypted_content: string`

              - `title: string`

              - `url: string`

              - `page_age: optional string or null`

            - `WebSearchToolRequestErrorObject object`

              - `type: "web_search_tool_result_error"`

              - `error_code: WebSearchToolResultErrorCode`

                - `"invalid_tool_input"`

                - `"unavailable"`

                - `"max_uses_exceeded"`

                - `"too_many_requests"`

                - `"query_too_long"`

                - `"request_too_large"`

          - `tool_use_id: string`

            pattern: ^srvtoolu_[a-zA-Z0-9_]+$

          - `cache_control: optional CacheControlEphemeral or null`

            Create a cache control breakpoint at this content block.

          - `caller: optional DirectCaller or ServerToolCaller or ServerToolCaller20260120`

            - `DirectCaller object`

              Tool invocation directly from the model.

            - `ServerToolCaller object`

              Tool invocation generated by a server-side tool.

            - `ServerToolCaller20260120 object`

        - `WebFetchToolResultBlockParam object`

          - `type: "web_fetch_tool_result"`

          - `content: WebFetchToolResultErrorBlockParam or WebFetchBlockParam`

            - `WebFetchToolResultErrorBlockParam object`

              - `type: "web_fetch_tool_result_error"`

              - `error_code: WebFetchToolResultErrorCode`

                - `"invalid_tool_input"`

                - `"url_too_long"`

                - `"url_not_allowed"`

                - `"url_not_in_prior_context"`

                - `"url_not_accessible"`

                - `"unsupported_content_type"`

                - `"too_many_requests"`

                - `"max_uses_exceeded"`

                - `"unavailable"`

                - `"content_too_large"`

            - `WebFetchBlockParam object`

              - `type: "web_fetch_result"`

              - `content: DocumentBlockParam`

              - `url: string`

                Fetched content URL

              - `retrieved_at: optional string or null`

                ISO 8601 timestamp when the content was retrieved

          - `tool_use_id: string`

            pattern: ^srvtoolu_[a-zA-Z0-9_]+$

          - `cache_control: optional CacheControlEphemeral or null`

            Create a cache control breakpoint at this content block.

          - `caller: optional DirectCaller or ServerToolCaller or ServerToolCaller20260120`

            - `DirectCaller object`

              Tool invocation directly from the model.

            - `ServerToolCaller object`

              Tool invocation generated by a server-side tool.

            - `ServerToolCaller20260120 object`

        - `CodeExecutionToolResultBlockParam object`

          - `type: "code_execution_tool_result"`

          - `content: CodeExecutionToolResultBlockParamContent`

            - `CodeExecutionToolResultErrorParam object`

              - `type: "code_execution_tool_result_error"`

              - `error_code: CodeExecutionToolResultErrorCode`

                - `"invalid_tool_input"`

                - `"unavailable"`

                - `"too_many_requests"`

                - `"execution_time_exceeded"`

            - `CodeExecutionResultBlockParam object`

              - `type: "code_execution_result"`

              - `content: array of CodeExecutionOutputBlockParam`

                - `type: "code_execution_output"`

                - `file_id: string`

              - `return_code: number`

              - `stderr: string`

              - `stdout: string`

            - `EncryptedCodeExecutionResultBlockParam object`

              The output and exit code of Python code that Claude ran with the code execution tool, with standard output in encrypted form, sent back in a later request.

              - `type: "encrypted_code_execution_result"`

              - `content: array of CodeExecutionOutputBlockParam`

                - `type: "code_execution_output"`

                - `file_id: string`

              - `encrypted_stdout: string`

              - `return_code: number`

              - `stderr: string`

          - `tool_use_id: string`

            pattern: ^srvtoolu_[a-zA-Z0-9_]+$

          - `cache_control: optional CacheControlEphemeral or null`

            Create a cache control breakpoint at this content block.

        - `BashCodeExecutionToolResultBlockParam object`

          - `type: "bash_code_execution_tool_result"`

          - `content: BashCodeExecutionToolResultErrorParam or BashCodeExecutionResultBlockParam`

            - `BashCodeExecutionToolResultErrorParam object`

              - `type: "bash_code_execution_tool_result_error"`

              - `error_code: BashCodeExecutionToolResultErrorCode`

                - `"invalid_tool_input"`

                - `"unavailable"`

                - `"too_many_requests"`

                - `"execution_time_exceeded"`

                - `"output_file_too_large"`

            - `BashCodeExecutionResultBlockParam object`

              - `type: "bash_code_execution_result"`

              - `content: array of BashCodeExecutionOutputBlockParam`

                - `type: "bash_code_execution_output"`

                - `file_id: string`

              - `return_code: number`

              - `stderr: string`

              - `stdout: string`

          - `tool_use_id: string`

            pattern: ^srvtoolu_[a-zA-Z0-9_]+$

          - `cache_control: optional CacheControlEphemeral or null`

            Create a cache control breakpoint at this content block.

        - `TextEditorCodeExecutionToolResultBlockParam object`

          - `type: "text_editor_code_execution_tool_result"`

          - `content: TextEditorCodeExecutionToolResultErrorParam or TextEditorCodeExecutionViewResultBlockParam or TextEditorCodeExecutionCreateResultBlockParam or TextEditorCodeExecutionStrReplaceResultBlockParam`

            - `TextEditorCodeExecutionToolResultErrorParam object`

              - `type: "text_editor_code_execution_tool_result_error"`

              - `error_code: TextEditorCodeExecutionToolResultErrorCode`

                - `"invalid_tool_input"`

                - `"unavailable"`

                - `"too_many_requests"`

                - `"execution_time_exceeded"`

                - `"file_not_found"`

              - `error_message: optional string or null`

            - `TextEditorCodeExecutionViewResultBlockParam object`

              - `type: "text_editor_code_execution_view_result"`

              - `content: string`

              - `file_type: "text" or "image" or "pdf"`

                - `"text"`

                - `"image"`

                - `"pdf"`

              - `num_lines: optional number or null`

              - `start_line: optional number or null`

              - `total_lines: optional number or null`

            - `TextEditorCodeExecutionCreateResultBlockParam object`

              - `type: "text_editor_code_execution_create_result"`

              - `is_file_update: boolean`

            - `TextEditorCodeExecutionStrReplaceResultBlockParam object`

              - `type: "text_editor_code_execution_str_replace_result"`

              - `lines: optional array of string or null`

              - `new_lines: optional number or null`

              - `new_start: optional number or null`

              - `old_lines: optional number or null`

              - `old_start: optional number or null`

          - `tool_use_id: string`

            pattern: ^srvtoolu_[a-zA-Z0-9_]+$

          - `cache_control: optional CacheControlEphemeral or null`

            Create a cache control breakpoint at this content block.

        - `ToolSearchToolResultBlockParam object`

          - `type: "tool_search_tool_result"`

          - `content: ToolSearchToolResultErrorParam or ToolSearchToolSearchResultBlockParam`

            - `ToolSearchToolResultErrorParam object`

              - `type: "tool_search_tool_result_error"`

              - `error_code: ToolSearchToolResultErrorCode`

                - `"invalid_tool_input"`

                - `"unavailable"`

                - `"too_many_requests"`

                - `"execution_time_exceeded"`

              - `error_message: optional string or null`

            - `ToolSearchToolSearchResultBlockParam object`

              - `type: "tool_search_tool_search_result"`

              - `tool_references: array of ToolReferenceBlockParam`

                - `type: "tool_reference"`

                - `tool_name: string`

                  minLength: 1, maxLength: 256, pattern: ^[a-zA-Z0-9_-]{1,256}$

                - `cache_control: optional CacheControlEphemeral or null`

                  Create a cache control breakpoint at this content block.

          - `tool_use_id: string`

            pattern: ^srvtoolu_[a-zA-Z0-9_]+$

          - `cache_control: optional CacheControlEphemeral or null`

            Create a cache control breakpoint at this content block.

        - `ContainerUploadBlockParam object`

          A content block that represents a file to be uploaded to the container
          Files uploaded via this block will be available in the container's input directory.

          - `type: "container_upload"`

          - `file_id: string`

          - `cache_control: optional CacheControlEphemeral or null`

            Create a cache control breakpoint at this content block.

    - `role: "user"`

  - `AssistantMessageParam object`

    - `content: MessageContentParam`

    - `role: "assistant"`

  - `SystemMessageParam object`

    - `content: string or array of TextBlockParam`

      - `string`

      - `Blocks = array of TextBlockParam`

        - `type: "text"`

        - `text: string`

          minLength: 1

        - `cache_control: optional CacheControlEphemeral or null`

          Create a cache control breakpoint at this content block.

        - `citations: optional array of TextCitationParam or null`

    - `role: "system"`

- `model: Model`

  The model that will complete your prompt.

  See [models](https://docs.anthropic.com/en/docs/models-overview) for additional details and options.

  - `"claude-opus-5-6"`

    Powerful intelligence for coding, knowledge work, and long-running agents

  - `"claude-sonnet-5-6"`

    Efficient model for coding and agents

  - `"claude-fable-5-2"`

    Built for the most ambitious work in coding, enterprise workflows, and the sciences

  - `"claude-mythos-5-2"`

    Built for the most demanding cybersecurity and life sciences research, available through verification programs

  - `"claude-haiku-5-5"`

    Fastest model for high-volume, real-time tasks

  - `"claude-sonnet-5-5"`

    Efficient model for coding and agents

  - `"claude-fable-5-1"`

    Frontier intelligence for ambitious tasks across coding, scientific discovery, and enterprise workflows

  - `"claude-opus-5-5"`

    Powerful intelligence for coding, knowledge work, and long-running agents

  - `"claude-mythos-5-1"`

    Our most capable model for cybersecurity and biology research, available through trusted access programs

  - `"claude-sonnet-5"`

    Efficient model for coding and agents

  - `"claude-fable-5"`

    Next generation of intelligence for the hardest knowledge work and coding problems

  - `"claude-mythos-5"`

    Most capable model for cybersecurity and biology research

  - `"claude-opus-5"`

    Powerful intelligence for long-running agents and coding

  - `"claude-opus-4-8"`

    Powerful intelligence for long-running agents and coding

  - `"claude-opus-4-7"`

    Powerful intelligence for long-running agents and coding

  - `"claude-opus-4-6"`

    Powerful intelligence for long-running agents and coding

  - `"claude-sonnet-4-6"`

    Best combination of speed and intelligence

  - `"claude-haiku-4-5"`

  - `"claude-haiku-4-5-20251001"`

  - `"claude-opus-4-5"`

    **Deprecated**: Will reach end-of-life on January 22, 2027. Please migrate to claude-opus-5-5. Visit https://docs.anthropic.com/en/docs/resources/model-deprecations for more information.

    Powerful intelligence for long-running agents and coding

  - `"claude-opus-4-5-20251101"`

    **Deprecated**: Will reach end-of-life on January 22, 2027. Please migrate to claude-opus-5-5. Visit https://docs.anthropic.com/en/docs/resources/model-deprecations for more information.

    Powerful intelligence for long-running agents and coding

  - `string`

- `cache_control: optional CacheControlEphemeral or null`

  Top-level cache control automatically applies a cache_control marker to the last cacheable block in the request.

- `output_config: optional OutputConfig`

  Configuration options for the model's output, such as the output format.

  - `effort: optional "low" or "medium" or "high" or 2 more or null`

    How much effort the model should put into its response. Higher effort levels may result in more thorough analysis but take longer.

    Valid values are `low`, `medium`, `high`, `xhigh`, or `max`.

    - `"low"`

    - `"medium"`

    - `"high"`

    - `"xhigh"`

    - `"max"`

  - `format: optional JSONOutputFormat or null`

    A schema to specify Claude's output format in responses. See [structured outputs](https://platform.claude.com/docs/en/build-with-claude/structured-outputs?sdk=http)

    - `type: "json_schema"`

    - `schema: map[unknown]`

      The JSON schema of the format

- `speed: optional "standard" or "fast" or null`

  The inference speed mode for this request. `"fast"` enables high output-tokens-per-second inference.

  Some models require the `fast-mode-2026-02-01` beta header when `speed` is `"fast"`. See [fast mode](https://platform.claude.com/docs/en/build-with-claude/fast-mode?sdk=http) for which models.

  - `"standard"`

  - `"fast"`

- `system: optional string or array of TextBlockParam`

  System prompt.

  A system prompt is a way of providing context and instructions to Claude, such as specifying a particular goal or role. See our [guide to system prompts](https://platform.claude.com/docs/en/build-with-claude/prompt-engineering/claude-prompting-best-practices?sdk=http#give-claude-a-role).

  - `string`

  - `array of TextBlockParam`

    - `type: "text"`

    - `text: string`

      minLength: 1

    - `cache_control: optional CacheControlEphemeral or null`

      Create a cache control breakpoint at this content block.

    - `citations: optional array of TextCitationParam or null`

- `thinking: optional ThinkingConfigParam`

  Configuration for Claude's thinking.

  With `{"type": "adaptive"}`, Claude decides when and how much to think. With `{"type": "enabled"}` (manual extended thinking), you set a `budget_tokens` of at least 1,024. Thinking tokens count toward your `max_tokens` limit.

  Which `type` values are accepted, and what happens when you omit `thinking`, depend on the model. See [thinking](https://platform.claude.com/docs/en/build-with-claude/thinking?sdk=http#configuring-thinking) for each model's behavior.

  - `ThinkingConfigEnabled object`

    - `type: "enabled"`

    - `budget_tokens: number`

      Determines how many tokens Claude can use for its internal reasoning process. Larger budgets can enable more thorough analysis for complex problems, improving response quality.

      Must be ≥1024 and less than `max_tokens`.

      See [extended thinking](https://platform.claude.com/docs/en/build-with-claude/extended-thinking?sdk=http) for details.

      minimum: 1024

    - `display: optional "summarized" or "omitted" or null`

      Controls how thinking content appears in the response. When set to `summarized`, thinking is returned normally. When set to `omitted`, thinking content is redacted but a signature is returned for multi-turn continuity. The default depends on the model; see [Controlling thinking display](https://platform.claude.com/docs/en/build-with-claude/thinking?sdk=http#controlling-thinking-display).

      - `"summarized"`

      - `"omitted"`

  - `ThinkingConfigDisabled object`

    - `type: "disabled"`

  - `ThinkingConfigBetweenTools object`

    - `type: "between_tools"`

  - `ThinkingConfigAdaptive object`

    - `type: "adaptive"`

    - `display: optional "summarized" or "omitted" or null`

      Controls how thinking content appears in the response. When set to `summarized`, thinking is returned normally. When set to `omitted`, thinking content is redacted but a signature is returned for multi-turn continuity. The default depends on the model; see [Controlling thinking display](https://platform.claude.com/docs/en/build-with-claude/thinking?sdk=http#controlling-thinking-display).

      - `"summarized"`

      - `"omitted"`

- `tool_choice: optional ToolChoice`

  How the model should use the provided tools. The model can use a specific tool, any available tool, decide by itself, or not use tools at all.

  - `ToolChoiceAuto object`

    The model will automatically decide whether to use tools.

    - `type: "auto"`

    - `disable_parallel_tool_use: optional boolean`

      Whether to disable parallel tool use.

      Defaults to `false`. If set to `true`, the model will output at most one tool use.

  - `ToolChoiceAny object`

    The model will use any available tools.

    - `type: "any"`

    - `disable_parallel_tool_use: optional boolean`

      Whether to disable parallel tool use.

      Defaults to `false`. If set to `true`, the model will output exactly one tool use.

  - `ToolChoiceTool object`

    The model will use the specified tool with `tool_choice.name`.

    - `type: "tool"`

    - `name: string`

      The name of the tool to use.

    - `disable_parallel_tool_use: optional boolean`

      Whether to disable parallel tool use.

      Defaults to `false`. If set to `true`, the model will output exactly one tool use.

  - `ToolChoiceNone object`

    The model will not be allowed to use tools.

    - `type: "none"`

- `tools: optional array of MessageCountTokensTool`

  Definitions of tools that the model may use.

  If you include `tools` in your API request, the model may return `tool_use` content blocks that represent the model's use of those tools. You can then run those tools using the tool input generated by the model and then optionally return results back to the model using `tool_result` content blocks.

  There are two types of tools: **client tools** and **server tools**. The behavior described below applies to client tools. For [server tools](https://platform.claude.com/docs/en/agents-and-tools/tool-use/server-tools?sdk=http), see their individual documentation as each has its own behavior (e.g., the [web search tool](https://platform.claude.com/docs/en/agents-and-tools/tool-use/web-search-tool?sdk=http)).

  Each tool definition includes:

  * `name`: Name of the tool.
  * `description`: Optional, but strongly-recommended description of the tool.
  * `input_schema`: [JSON schema](https://json-schema.org/draft/2020-12) for the tool `input` shape that the model will produce in `tool_use` output content blocks.

  For example, if you defined `tools` as:

  ```json
  [
    {
      "name": "get_stock_price",
      "description": "Get the current stock price for a given ticker symbol.",
      "input_schema": {
        "type": "object",
        "properties": {
          "ticker": {
            "type": "string",
            "description": "The stock ticker symbol, e.g. AAPL for Apple Inc."
          }
        },
        "required": ["ticker"]
      }
    }
  ]
  ```

  And then asked the model "What's the S&P 500 at today?", the model might produce `tool_use` content blocks in the response like this:

  ```json
  [
    {
      "type": "tool_use",
      "id": "toolu_01D7FLrfh4GYq7yT1ULFeyMV",
      "name": "get_stock_price",
      "input": { "ticker": "^GSPC" }
    }
  ]
  ```

  You might then run your `get_stock_price` tool with `{"ticker": "^GSPC"}` as an input, and return the following back to the model in a subsequent `user` message:

  ```json
  [
    {
      "type": "tool_result",
      "tool_use_id": "toolu_01D7FLrfh4GYq7yT1ULFeyMV",
      "content": "259.75 USD"
    }
  ]
  ```

  Tools can be used for workflows that include running client-side tools and functions, or more generally whenever you want the model to produce a particular JSON structure of output.

  See our [guide](https://platform.claude.com/docs/en/agents-and-tools/tool-use/overview?sdk=http) for more details.

  - `Tool object`

    - `type: optional "custom" or null`

    - `input_schema: object`

      [JSON schema](https://json-schema.org/draft/2020-12) for this tool's input.

      This defines the shape of the `input` that your tool accepts and that the model will produce.

      - `type: "object"`

      - `properties: optional map[unknown] or null`

      - `required: optional array of string or null`

    - `name: string`

      Name of the tool.

      This is how the tool will be called by the model and in `tool_use` blocks.

      minLength: 1, maxLength: 128, pattern: ^[a-zA-Z0-9_-]{1,128}$

    - `allowed_callers: optional array of "direct" or "code_execution_20250825" or "code_execution_20260120" or "code_execution_20260521"`

      - `"direct"`

      - `"code_execution_20250825"`

      - `"code_execution_20260120"`

      - `"code_execution_20260521"`

    - `cache_control: optional CacheControlEphemeral or null`

      Create a cache control breakpoint at this content block.

    - `defer_loading: optional boolean`

      If true, tool will not be included in initial system prompt. Only loaded when returned via tool_reference from tool search.

    - `description: optional string`

      Description of what this tool does.

      Tool descriptions should be as detailed as possible. The more information that the model has about what the tool is and how to use it, the better it will perform. You can use natural language descriptions to reinforce important aspects of the tool input JSON schema.

    - `eager_input_streaming: optional boolean or null`

      Enable eager input streaming for this tool. When true, tool input parameters will be streamed incrementally as they are generated, and types will be inferred on-the-fly rather than buffering the full JSON output. When false, streaming is disabled for this tool even if the fine-grained-tool-streaming beta is active. When null (default), uses the default behavior based on beta headers.

    - `input_examples: optional array of map[unknown]`

    - `strict: optional boolean`

      When true, guarantees schema validation on tool names and inputs

  - `ToolBash20250124 object`

    - `type: "bash_20250124"`

    - `name: "bash"`

      Name of the tool.

      This is how the tool will be called by the model and in `tool_use` blocks.

    - `allowed_callers: optional array of "direct" or "code_execution_20250825" or "code_execution_20260120" or "code_execution_20260521"`

      - `"direct"`

      - `"code_execution_20250825"`

      - `"code_execution_20260120"`

      - `"code_execution_20260521"`

    - `cache_control: optional CacheControlEphemeral or null`

      Create a cache control breakpoint at this content block.

    - `defer_loading: optional boolean`

      If true, tool will not be included in initial system prompt. Only loaded when returned via tool_reference from tool search.

    - `input_examples: optional array of map[unknown]`

    - `strict: optional boolean`

      When true, guarantees schema validation on tool names and inputs

  - `CodeExecutionTool20250522 object`

    - `type: "code_execution_20250522"`

    - `name: "code_execution"`

      Name of the tool.

      This is how the tool will be called by the model and in `tool_use` blocks.

    - `allowed_callers: optional array of "direct" or "code_execution_20250825" or "code_execution_20260120" or "code_execution_20260521"`

      - `"direct"`

      - `"code_execution_20250825"`

      - `"code_execution_20260120"`

      - `"code_execution_20260521"`

    - `cache_control: optional CacheControlEphemeral or null`

      Create a cache control breakpoint at this content block.

    - `defer_loading: optional boolean`

      If true, tool will not be included in initial system prompt. Only loaded when returned via tool_reference from tool search.

    - `strict: optional boolean`

      When true, guarantees schema validation on tool names and inputs

  - `CodeExecutionTool20250825 object`

    - `type: "code_execution_20250825"`

    - `name: "code_execution"`

      Name of the tool.

      This is how the tool will be called by the model and in `tool_use` blocks.

    - `allowed_callers: optional array of "direct" or "code_execution_20250825" or "code_execution_20260120" or "code_execution_20260521"`

      - `"direct"`

      - `"code_execution_20250825"`

      - `"code_execution_20260120"`

      - `"code_execution_20260521"`

    - `cache_control: optional CacheControlEphemeral or null`

      Create a cache control breakpoint at this content block.

    - `defer_loading: optional boolean`

      If true, tool will not be included in initial system prompt. Only loaded when returned via tool_reference from tool search.

    - `strict: optional boolean`

      When true, guarantees schema validation on tool names and inputs

  - `CodeExecutionTool20260120 object`

    A `tools` entry for the code execution tool, version `code_execution_20260120`. It adds REPL state persistence to version `code_execution_20250825`.

    REPL state persistence applies with programmatic tool calling. With it, the Python interpreter state, such as variable bindings, persists across requests that reuse the container.

    See the [code execution tool guide](https://platform.claude.com/docs/en/agents-and-tools/tool-use/code-execution-tool?sdk=http#tool-versions) to learn what each tool version adds.

    - `type: "code_execution_20260120"`

    - `name: "code_execution"`

      Name of the tool.

      This is how the tool will be called by the model and in `tool_use` blocks.

    - `allowed_callers: optional array of "direct" or "code_execution_20250825" or "code_execution_20260120" or "code_execution_20260521"`

      - `"direct"`

      - `"code_execution_20250825"`

      - `"code_execution_20260120"`

      - `"code_execution_20260521"`

    - `cache_control: optional CacheControlEphemeral or null`

      Create a cache control breakpoint at this content block.

    - `defer_loading: optional boolean`

      If true, tool will not be included in initial system prompt. Only loaded when returned via tool_reference from tool search.

    - `strict: optional boolean`

      When true, guarantees schema validation on tool names and inputs

  - `CodeExecutionTool20260521 object`

    Code execution tool with REPL state persistence.

    - `type: "code_execution_20260521"`

    - `name: "code_execution"`

      Name of the tool.

      This is how the tool will be called by the model and in `tool_use` blocks.

    - `allowed_callers: optional array of "direct" or "code_execution_20250825" or "code_execution_20260120" or "code_execution_20260521"`

      - `"direct"`

      - `"code_execution_20250825"`

      - `"code_execution_20260120"`

      - `"code_execution_20260521"`

    - `cache_control: optional CacheControlEphemeral or null`

      Create a cache control breakpoint at this content block.

    - `defer_loading: optional boolean`

      If true, tool will not be included in initial system prompt. Only loaded when returned via tool_reference from tool search.

    - `strict: optional boolean`

      When true, guarantees schema validation on tool names and inputs

  - `BrowserToolset20260801 object`

    The browser toolset: a single `tools[]` entry (carrying no
    `name`) that declares the browser tool family. The model is served
    the family's tool with any members disabled via `configs` removed
    from its schema.

    - `type: "browser_toolset_20260801"`

    - `cache_control: optional CacheControlEphemeral or null`

      Create a cache control breakpoint at this content block.

    - `configs: optional BrowserToolsetConfigs or null`

      Sparse per-member overrides, keyed by member name. Absent, null, and {} are equivalent; a member's defaults apply wherever its key is absent.

      - `type: optional BrowserTypeConfig or null`

        `type`'s config overrides.

        - `defer_loading: optional boolean or null`

          Defer loading for this member. Must resolve to the same value on every enabled member of the toolset.

        - `enabled: optional boolean or null`

          Whether this member is offered to the model. Default is per member, per the toolset's documentation. A member whose enabled resolves false is withheld from the served schema.

      - `close_tab: optional BrowserCloseTabConfig or null`

        `close_tab`'s config overrides.

        - `defer_loading: optional boolean or null`

          Defer loading for this member. Must resolve to the same value on every enabled member of the toolset.

        - `enabled: optional boolean or null`

          Whether this member is offered to the model. Default is per member, per the toolset's documentation. A member whose enabled resolves false is withheld from the served schema.

      - `double_click: optional BrowserDoubleClickConfig or null`

        `double_click`'s config overrides.

        - `defer_loading: optional boolean or null`

          Defer loading for this member. Must resolve to the same value on every enabled member of the toolset.

        - `enabled: optional boolean or null`

          Whether this member is offered to the model. Default is per member, per the toolset's documentation. A member whose enabled resolves false is withheld from the served schema.

      - `file_upload: optional BrowserFileUploadConfig or null`

        `file_upload`'s config overrides.

        - `defer_loading: optional boolean or null`

          Defer loading for this member. Must resolve to the same value on every enabled member of the toolset.

        - `enabled: optional boolean or null`

          Whether this member is offered to the model. Default is per member, per the toolset's documentation. A member whose enabled resolves false is withheld from the served schema.

      - `find: optional BrowserFindConfig or null`

        `find`'s config overrides.

        - `defer_loading: optional boolean or null`

          Defer loading for this member. Must resolve to the same value on every enabled member of the toolset.

        - `enabled: optional boolean or null`

          Whether this member is offered to the model. Default is per member, per the toolset's documentation. A member whose enabled resolves false is withheld from the served schema.

      - `form_input: optional BrowserFormInputConfig or null`

        `form_input`'s config overrides.

        - `defer_loading: optional boolean or null`

          Defer loading for this member. Must resolve to the same value on every enabled member of the toolset.

        - `enabled: optional boolean or null`

          Whether this member is offered to the model. Default is per member, per the toolset's documentation. A member whose enabled resolves false is withheld from the served schema.

      - `get_page_text: optional BrowserGetPageTextConfig or null`

        `get_page_text`'s config overrides.

        - `defer_loading: optional boolean or null`

          Defer loading for this member. Must resolve to the same value on every enabled member of the toolset.

        - `enabled: optional boolean or null`

          Whether this member is offered to the model. Default is per member, per the toolset's documentation. A member whose enabled resolves false is withheld from the served schema.

      - `hold_key: optional BrowserHoldKeyConfig or null`

        `hold_key`'s config overrides.

        - `defer_loading: optional boolean or null`

          Defer loading for this member. Must resolve to the same value on every enabled member of the toolset.

        - `enabled: optional boolean or null`

          Whether this member is offered to the model. Default is per member, per the toolset's documentation. A member whose enabled resolves false is withheld from the served schema.

      - `hover: optional BrowserHoverConfig or null`

        `hover`'s config overrides.

        - `defer_loading: optional boolean or null`

          Defer loading for this member. Must resolve to the same value on every enabled member of the toolset.

        - `enabled: optional boolean or null`

          Whether this member is offered to the model. Default is per member, per the toolset's documentation. A member whose enabled resolves false is withheld from the served schema.

      - `javascript_exec: optional BrowserJavaScriptExecConfig or null`

        `javascript_exec`'s config overrides.

        - `defer_loading: optional boolean or null`

          Defer loading for this member. Must resolve to the same value on every enabled member of the toolset.

        - `enabled: optional boolean or null`

          Whether this member is offered to the model. Default is per member, per the toolset's documentation. A member whose enabled resolves false is withheld from the served schema.

      - `key: optional BrowserKeyConfig or null`

        `key`'s config overrides.

        - `defer_loading: optional boolean or null`

          Defer loading for this member. Must resolve to the same value on every enabled member of the toolset.

        - `enabled: optional boolean or null`

          Whether this member is offered to the model. Default is per member, per the toolset's documentation. A member whose enabled resolves false is withheld from the served schema.

      - `left_click: optional BrowserLeftClickConfig or null`

        `left_click`'s config overrides.

        - `defer_loading: optional boolean or null`

          Defer loading for this member. Must resolve to the same value on every enabled member of the toolset.

        - `enabled: optional boolean or null`

          Whether this member is offered to the model. Default is per member, per the toolset's documentation. A member whose enabled resolves false is withheld from the served schema.

      - `left_click_drag: optional BrowserLeftClickDragConfig or null`

        `left_click_drag`'s config overrides.

        - `defer_loading: optional boolean or null`

          Defer loading for this member. Must resolve to the same value on every enabled member of the toolset.

        - `enabled: optional boolean or null`

          Whether this member is offered to the model. Default is per member, per the toolset's documentation. A member whose enabled resolves false is withheld from the served schema.

      - `left_mouse_down: optional BrowserLeftMouseDownConfig or null`

        `left_mouse_down`'s config overrides.

        - `defer_loading: optional boolean or null`

          Defer loading for this member. Must resolve to the same value on every enabled member of the toolset.

        - `enabled: optional boolean or null`

          Whether this member is offered to the model. Default is per member, per the toolset's documentation. A member whose enabled resolves false is withheld from the served schema.

      - `left_mouse_up: optional BrowserLeftMouseUpConfig or null`

        `left_mouse_up`'s config overrides.

        - `defer_loading: optional boolean or null`

          Defer loading for this member. Must resolve to the same value on every enabled member of the toolset.

        - `enabled: optional boolean or null`

          Whether this member is offered to the model. Default is per member, per the toolset's documentation. A member whose enabled resolves false is withheld from the served schema.

      - `list_tabs: optional BrowserListTabsConfig or null`

        `list_tabs`'s config overrides.

        - `defer_loading: optional boolean or null`

          Defer loading for this member. Must resolve to the same value on every enabled member of the toolset.

        - `enabled: optional boolean or null`

          Whether this member is offered to the model. Default is per member, per the toolset's documentation. A member whose enabled resolves false is withheld from the served schema.

      - `middle_click: optional BrowserMiddleClickConfig or null`

        `middle_click`'s config overrides.

        - `defer_loading: optional boolean or null`

          Defer loading for this member. Must resolve to the same value on every enabled member of the toolset.

        - `enabled: optional boolean or null`

          Whether this member is offered to the model. Default is per member, per the toolset's documentation. A member whose enabled resolves false is withheld from the served schema.

      - `mouse_move: optional BrowserMouseMoveConfig or null`

        `mouse_move`'s config overrides.

        - `defer_loading: optional boolean or null`

          Defer loading for this member. Must resolve to the same value on every enabled member of the toolset.

        - `enabled: optional boolean or null`

          Whether this member is offered to the model. Default is per member, per the toolset's documentation. A member whose enabled resolves false is withheld from the served schema.

      - `navigate: optional BrowserNavigateConfig or null`

        `navigate`'s config overrides.

        - `defer_loading: optional boolean or null`

          Defer loading for this member. Must resolve to the same value on every enabled member of the toolset.

        - `enabled: optional boolean or null`

          Whether this member is offered to the model. Default is per member, per the toolset's documentation. A member whose enabled resolves false is withheld from the served schema.

      - `new_tab: optional BrowserNewTabConfig or null`

        `new_tab`'s config overrides.

        - `defer_loading: optional boolean or null`

          Defer loading for this member. Must resolve to the same value on every enabled member of the toolset.

        - `enabled: optional boolean or null`

          Whether this member is offered to the model. Default is per member, per the toolset's documentation. A member whose enabled resolves false is withheld from the served schema.

      - `read_console: optional BrowserReadConsoleConfig or null`

        `read_console`'s config overrides.

        - `defer_loading: optional boolean or null`

          Defer loading for this member. Must resolve to the same value on every enabled member of the toolset.

        - `enabled: optional boolean or null`

          Whether this member is offered to the model. Default is per member, per the toolset's documentation. A member whose enabled resolves false is withheld from the served schema.

      - `read_network: optional BrowserReadNetworkConfig or null`

        `read_network`'s config overrides.

        - `defer_loading: optional boolean or null`

          Defer loading for this member. Must resolve to the same value on every enabled member of the toolset.

        - `enabled: optional boolean or null`

          Whether this member is offered to the model. Default is per member, per the toolset's documentation. A member whose enabled resolves false is withheld from the served schema.

      - `read_page: optional BrowserReadPageConfig or null`

        `read_page`'s config overrides.

        - `defer_loading: optional boolean or null`

          Defer loading for this member. Must resolve to the same value on every enabled member of the toolset.

        - `enabled: optional boolean or null`

          Whether this member is offered to the model. Default is per member, per the toolset's documentation. A member whose enabled resolves false is withheld from the served schema.

      - `right_click: optional BrowserRightClickConfig or null`

        `right_click`'s config overrides.

        - `defer_loading: optional boolean or null`

          Defer loading for this member. Must resolve to the same value on every enabled member of the toolset.

        - `enabled: optional boolean or null`

          Whether this member is offered to the model. Default is per member, per the toolset's documentation. A member whose enabled resolves false is withheld from the served schema.

      - `screenshot: optional BrowserScreenshotConfig or null`

        `screenshot`'s config overrides.

        - `defer_loading: optional boolean or null`

          Defer loading for this member. Must resolve to the same value on every enabled member of the toolset.

        - `enabled: optional boolean or null`

          Whether this member is offered to the model. Default is per member, per the toolset's documentation. A member whose enabled resolves false is withheld from the served schema.

      - `scroll: optional BrowserScrollConfig or null`

        `scroll`'s config overrides.

        - `defer_loading: optional boolean or null`

          Defer loading for this member. Must resolve to the same value on every enabled member of the toolset.

        - `enabled: optional boolean or null`

          Whether this member is offered to the model. Default is per member, per the toolset's documentation. A member whose enabled resolves false is withheld from the served schema.

      - `scroll_to: optional BrowserScrollToConfig or null`

        `scroll_to`'s config overrides.

        - `defer_loading: optional boolean or null`

          Defer loading for this member. Must resolve to the same value on every enabled member of the toolset.

        - `enabled: optional boolean or null`

          Whether this member is offered to the model. Default is per member, per the toolset's documentation. A member whose enabled resolves false is withheld from the served schema.

      - `switch_tab: optional BrowserSwitchTabConfig or null`

        `switch_tab`'s config overrides.

        - `defer_loading: optional boolean or null`

          Defer loading for this member. Must resolve to the same value on every enabled member of the toolset.

        - `enabled: optional boolean or null`

          Whether this member is offered to the model. Default is per member, per the toolset's documentation. A member whose enabled resolves false is withheld from the served schema.

      - `triple_click: optional BrowserTripleClickConfig or null`

        `triple_click`'s config overrides.

        - `defer_loading: optional boolean or null`

          Defer loading for this member. Must resolve to the same value on every enabled member of the toolset.

        - `enabled: optional boolean or null`

          Whether this member is offered to the model. Default is per member, per the toolset's documentation. A member whose enabled resolves false is withheld from the served schema.

      - `wait: optional BrowserWaitConfig or null`

        `wait`'s config overrides.

        - `defer_loading: optional boolean or null`

          Defer loading for this member. Must resolve to the same value on every enabled member of the toolset.

        - `enabled: optional boolean or null`

          Whether this member is offered to the model. Default is per member, per the toolset's documentation. A member whose enabled resolves false is withheld from the served schema.

      - `zoom: optional BrowserZoomConfig or null`

        `zoom`'s config overrides.

        - `defer_loading: optional boolean or null`

          Defer loading for this member. Must resolve to the same value on every enabled member of the toolset.

        - `enabled: optional boolean or null`

          Whether this member is offered to the model. Default is per member, per the toolset's documentation. A member whose enabled resolves false is withheld from the served schema.

  - `MemoryTool20250818 object`

    - `type: "memory_20250818"`

    - `name: "memory"`

      Name of the tool.

      This is how the tool will be called by the model and in `tool_use` blocks.

    - `allowed_callers: optional array of "direct" or "code_execution_20250825" or "code_execution_20260120" or "code_execution_20260521"`

      - `"direct"`

      - `"code_execution_20250825"`

      - `"code_execution_20260120"`

      - `"code_execution_20260521"`

    - `cache_control: optional CacheControlEphemeral or null`

      Create a cache control breakpoint at this content block.

    - `defer_loading: optional boolean`

      If true, tool will not be included in initial system prompt. Only loaded when returned via tool_reference from tool search.

    - `input_examples: optional array of map[unknown]`

    - `strict: optional boolean`

      When true, guarantees schema validation on tool names and inputs

  - `ComputerToolset20260801 object`

    The computer toolset: a single `tools[]` entry (carrying no
    `name`) that declares the computer tool family. The model is
    served the family's tool with any members disabled via `configs`
    removed from its schema. Every member is enabled by default, zoom
    included. The single-tool options `display_number` and
    `enable_zoom` are not fields of a toolset entry — it carries only
    `type`, `configs`, and `cache_control`; zoom is controlled
    via `configs.zoom.enabled`.

    - `type: "computer_toolset_20260801"`

    - `cache_control: optional CacheControlEphemeral or null`

      Create a cache control breakpoint at this content block.

    - `configs: optional ComputerToolsetConfigs or null`

      Sparse per-member overrides, keyed by member name. Absent, null, and {} are equivalent; a member's defaults apply wherever its key is absent.

      - `type: optional ComputerTypeConfig or null`

        `type`'s config overrides.

        - `defer_loading: optional boolean or null`

          Defer loading for this member. Must resolve to the same value on every enabled member of the toolset.

        - `enabled: optional boolean or null`

          Whether this member is offered to the model. Default is per member, per the toolset's documentation. A member whose enabled resolves false is withheld from the served schema.

      - `cursor_position: optional ComputerCursorPositionConfig or null`

        `cursor_position`'s config overrides.

        - `defer_loading: optional boolean or null`

          Defer loading for this member. Must resolve to the same value on every enabled member of the toolset.

        - `enabled: optional boolean or null`

          Whether this member is offered to the model. Default is per member, per the toolset's documentation. A member whose enabled resolves false is withheld from the served schema.

      - `double_click: optional ComputerDoubleClickConfig or null`

        `double_click`'s config overrides.

        - `defer_loading: optional boolean or null`

          Defer loading for this member. Must resolve to the same value on every enabled member of the toolset.

        - `enabled: optional boolean or null`

          Whether this member is offered to the model. Default is per member, per the toolset's documentation. A member whose enabled resolves false is withheld from the served schema.

      - `hold_key: optional ComputerHoldKeyConfig or null`

        `hold_key`'s config overrides.

        - `defer_loading: optional boolean or null`

          Defer loading for this member. Must resolve to the same value on every enabled member of the toolset.

        - `enabled: optional boolean or null`

          Whether this member is offered to the model. Default is per member, per the toolset's documentation. A member whose enabled resolves false is withheld from the served schema.

      - `key: optional ComputerKeyConfig or null`

        `key`'s config overrides.

        - `defer_loading: optional boolean or null`

          Defer loading for this member. Must resolve to the same value on every enabled member of the toolset.

        - `enabled: optional boolean or null`

          Whether this member is offered to the model. Default is per member, per the toolset's documentation. A member whose enabled resolves false is withheld from the served schema.

      - `left_click: optional ComputerLeftClickConfig or null`

        `left_click`'s config overrides.

        - `defer_loading: optional boolean or null`

          Defer loading for this member. Must resolve to the same value on every enabled member of the toolset.

        - `enabled: optional boolean or null`

          Whether this member is offered to the model. Default is per member, per the toolset's documentation. A member whose enabled resolves false is withheld from the served schema.

      - `left_click_drag: optional ComputerLeftClickDragConfig or null`

        `left_click_drag`'s config overrides.

        - `defer_loading: optional boolean or null`

          Defer loading for this member. Must resolve to the same value on every enabled member of the toolset.

        - `enabled: optional boolean or null`

          Whether this member is offered to the model. Default is per member, per the toolset's documentation. A member whose enabled resolves false is withheld from the served schema.

      - `left_mouse_down: optional ComputerLeftMouseDownConfig or null`

        `left_mouse_down`'s config overrides.

        - `defer_loading: optional boolean or null`

          Defer loading for this member. Must resolve to the same value on every enabled member of the toolset.

        - `enabled: optional boolean or null`

          Whether this member is offered to the model. Default is per member, per the toolset's documentation. A member whose enabled resolves false is withheld from the served schema.

      - `left_mouse_up: optional ComputerLeftMouseUpConfig or null`

        `left_mouse_up`'s config overrides.

        - `defer_loading: optional boolean or null`

          Defer loading for this member. Must resolve to the same value on every enabled member of the toolset.

        - `enabled: optional boolean or null`

          Whether this member is offered to the model. Default is per member, per the toolset's documentation. A member whose enabled resolves false is withheld from the served schema.

      - `middle_click: optional ComputerMiddleClickConfig or null`

        `middle_click`'s config overrides.

        - `defer_loading: optional boolean or null`

          Defer loading for this member. Must resolve to the same value on every enabled member of the toolset.

        - `enabled: optional boolean or null`

          Whether this member is offered to the model. Default is per member, per the toolset's documentation. A member whose enabled resolves false is withheld from the served schema.

      - `mouse_move: optional ComputerMouseMoveConfig or null`

        `mouse_move`'s config overrides.

        - `defer_loading: optional boolean or null`

          Defer loading for this member. Must resolve to the same value on every enabled member of the toolset.

        - `enabled: optional boolean or null`

          Whether this member is offered to the model. Default is per member, per the toolset's documentation. A member whose enabled resolves false is withheld from the served schema.

      - `right_click: optional ComputerRightClickConfig or null`

        `right_click`'s config overrides.

        - `defer_loading: optional boolean or null`

          Defer loading for this member. Must resolve to the same value on every enabled member of the toolset.

        - `enabled: optional boolean or null`

          Whether this member is offered to the model. Default is per member, per the toolset's documentation. A member whose enabled resolves false is withheld from the served schema.

      - `screenshot: optional ComputerScreenshotConfig or null`

        `screenshot`'s config overrides.

        - `defer_loading: optional boolean or null`

          Defer loading for this member. Must resolve to the same value on every enabled member of the toolset.

        - `enabled: optional boolean or null`

          Whether this member is offered to the model. Default is per member, per the toolset's documentation. A member whose enabled resolves false is withheld from the served schema.

      - `scroll: optional ComputerScrollConfig or null`

        `scroll`'s config overrides.

        - `defer_loading: optional boolean or null`

          Defer loading for this member. Must resolve to the same value on every enabled member of the toolset.

        - `enabled: optional boolean or null`

          Whether this member is offered to the model. Default is per member, per the toolset's documentation. A member whose enabled resolves false is withheld from the served schema.

      - `triple_click: optional ComputerTripleClickConfig or null`

        `triple_click`'s config overrides.

        - `defer_loading: optional boolean or null`

          Defer loading for this member. Must resolve to the same value on every enabled member of the toolset.

        - `enabled: optional boolean or null`

          Whether this member is offered to the model. Default is per member, per the toolset's documentation. A member whose enabled resolves false is withheld from the served schema.

      - `wait: optional ComputerWaitConfig or null`

        `wait`'s config overrides.

        - `defer_loading: optional boolean or null`

          Defer loading for this member. Must resolve to the same value on every enabled member of the toolset.

        - `enabled: optional boolean or null`

          Whether this member is offered to the model. Default is per member, per the toolset's documentation. A member whose enabled resolves false is withheld from the served schema.

      - `zoom: optional ComputerZoomConfig or null`

        `zoom`'s config overrides.

        - `defer_loading: optional boolean or null`

          Defer loading for this member. Must resolve to the same value on every enabled member of the toolset.

        - `enabled: optional boolean or null`

          Whether this member is offered to the model. Default is per member, per the toolset's documentation. A member whose enabled resolves false is withheld from the served schema.

  - `ToolTextEditor20250124 object`

    - `type: "text_editor_20250124"`

    - `name: "str_replace_editor"`

      Name of the tool.

      This is how the tool will be called by the model and in `tool_use` blocks.

    - `allowed_callers: optional array of "direct" or "code_execution_20250825" or "code_execution_20260120" or "code_execution_20260521"`

      - `"direct"`

      - `"code_execution_20250825"`

      - `"code_execution_20260120"`

      - `"code_execution_20260521"`

    - `cache_control: optional CacheControlEphemeral or null`

      Create a cache control breakpoint at this content block.

    - `defer_loading: optional boolean`

      If true, tool will not be included in initial system prompt. Only loaded when returned via tool_reference from tool search.

    - `input_examples: optional array of map[unknown]`

    - `strict: optional boolean`

      When true, guarantees schema validation on tool names and inputs

  - `ToolTextEditor20250429 object`

    - `type: "text_editor_20250429"`

    - `name: "str_replace_based_edit_tool"`

      Name of the tool.

      This is how the tool will be called by the model and in `tool_use` blocks.

    - `allowed_callers: optional array of "direct" or "code_execution_20250825" or "code_execution_20260120" or "code_execution_20260521"`

      - `"direct"`

      - `"code_execution_20250825"`

      - `"code_execution_20260120"`

      - `"code_execution_20260521"`

    - `cache_control: optional CacheControlEphemeral or null`

      Create a cache control breakpoint at this content block.

    - `defer_loading: optional boolean`

      If true, tool will not be included in initial system prompt. Only loaded when returned via tool_reference from tool search.

    - `input_examples: optional array of map[unknown]`

    - `strict: optional boolean`

      When true, guarantees schema validation on tool names and inputs

  - `ToolTextEditor20250728 object`

    - `type: "text_editor_20250728"`

    - `name: "str_replace_based_edit_tool"`

      Name of the tool.

      This is how the tool will be called by the model and in `tool_use` blocks.

    - `allowed_callers: optional array of "direct" or "code_execution_20250825" or "code_execution_20260120" or "code_execution_20260521"`

      - `"direct"`

      - `"code_execution_20250825"`

      - `"code_execution_20260120"`

      - `"code_execution_20260521"`

    - `cache_control: optional CacheControlEphemeral or null`

      Create a cache control breakpoint at this content block.

    - `defer_loading: optional boolean`

      If true, tool will not be included in initial system prompt. Only loaded when returned via tool_reference from tool search.

    - `input_examples: optional array of map[unknown]`

    - `max_characters: optional number or null`

      Maximum number of characters to display when viewing a file. If not specified, defaults to displaying the full file.

      minimum: 1

    - `strict: optional boolean`

      When true, guarantees schema validation on tool names and inputs

  - `WebSearchTool20250305 object`

    - `type: "web_search_20250305"`

    - `name: "web_search"`

      Name of the tool.

      This is how the tool will be called by the model and in `tool_use` blocks.

    - `allowed_callers: optional array of "direct" or "code_execution_20250825" or "code_execution_20260120" or "code_execution_20260521"`

      - `"direct"`

      - `"code_execution_20250825"`

      - `"code_execution_20260120"`

      - `"code_execution_20260521"`

    - `allowed_domains: optional array of string or null`

      If provided, only these domains will be included in results. Cannot be used alongside `blocked_domains`.

    - `blocked_domains: optional array of string or null`

      If provided, these domains will never appear in results. Cannot be used alongside `allowed_domains`.

    - `cache_control: optional CacheControlEphemeral or null`

      Create a cache control breakpoint at this content block.

    - `defer_loading: optional boolean`

      If true, tool will not be included in initial system prompt. Only loaded when returned via tool_reference from tool search.

    - `max_uses: optional number or null`

      Maximum number of times the tool can be used in the API request.

      minimum: 1

    - `strict: optional boolean`

      When true, guarantees schema validation on tool names and inputs

    - `user_location: optional UserLocation or null`

      Parameters for the user's location. Used to provide more relevant search results.

      - `type: "approximate"`

      - `city: optional string or null`

        The city of the user.

        minLength: 1, maxLength: 255

      - `country: optional string or null`

        The two letter [ISO country code](https://en.wikipedia.org/wiki/ISO_3166-1_alpha-2) of the user.

        minLength: 2, maxLength: 2

      - `region: optional string or null`

        The region of the user.

        minLength: 1, maxLength: 255

      - `timezone: optional string or null`

        The [IANA timezone](https://nodatime.org/TimeZones) of the user.

        minLength: 1, maxLength: 255

  - `WebFetchTool20250910 object`

    - `type: "web_fetch_20250910"`

    - `name: "web_fetch"`

      Name of the tool.

      This is how the tool will be called by the model and in `tool_use` blocks.

    - `allowed_callers: optional array of "direct" or "code_execution_20250825" or "code_execution_20260120" or "code_execution_20260521"`

      - `"direct"`

      - `"code_execution_20250825"`

      - `"code_execution_20260120"`

      - `"code_execution_20260521"`

    - `allowed_domains: optional array of string or null`

      List of domains to allow fetching from

    - `blocked_domains: optional array of string or null`

      List of domains to block fetching from

    - `cache_control: optional CacheControlEphemeral or null`

      Create a cache control breakpoint at this content block.

    - `citations: optional CitationsConfigParam or null`

      Citations configuration for fetched documents. Citations are disabled by default.

    - `defer_loading: optional boolean`

      If true, tool will not be included in initial system prompt. Only loaded when returned via tool_reference from tool search.

    - `max_content_tokens: optional number or null`

      Maximum number of tokens used by including web page text content in the context. The limit is approximate and does not apply to binary content such as PDFs.

      minimum: 1

    - `max_uses: optional number or null`

      Maximum number of times the tool can be used in the API request.

      minimum: 1

    - `strict: optional boolean`

      When true, guarantees schema validation on tool names and inputs

    - `url_sources: optional WebFetchURLSources or null`

      Which sources contribute to the set of URLs the tool may fetch. Omitted means every source.

      - `client_tool_results: optional WebFetchURLSourceAll or WebFetchURLSourceNone or WebFetchURLSourceOnly or WebFetchURLSourceExcept`

        Which client tools' results contribute fetchable URLs: "all", "none", or an only or except list of client tool names from tools[].

        - `WebFetchURLSourceAll object`

          The `url_sources` variant under which a source contributes in
          full: every result of the tool filter's source, or all user input.

          - `type: "all"`

        - `WebFetchURLSourceNone object`

          The `url_sources` variant under which a source contributes nothing:
          no result of the tool filter's source, or no user input.

          - `type: "none"`

        - `WebFetchURLSourceOnly object`

          The tool filter variant under which only the named tools' results
          contribute.

          - `type: "only"`

          - `tools: array of WebFetchURLSourceToolReference`

            - `type: "tool_reference"`

            - `name: string`

        - `WebFetchURLSourceExcept object`

          The tool filter variant under which every result but the named
          tools' contributes.

          - `type: "except"`

          - `tools: array of WebFetchURLSourceToolReference`

            - `type: "tool_reference"`

            - `name: string`

      - `server_tool_results: optional WebFetchURLSourceAll or WebFetchURLSourceNone or WebFetchURLSourceOnly or WebFetchURLSourceExcept`

        Which server tools' results contribute fetchable URLs: "all", "none", or an only or except list of server tool names from tools[]; only web_search and web_fetch results ever contribute.

        - `WebFetchURLSourceAll object`

          The `url_sources` variant under which a source contributes in
          full: every result of the tool filter's source, or all user input.

        - `WebFetchURLSourceNone object`

          The `url_sources` variant under which a source contributes nothing:
          no result of the tool filter's source, or no user input.

        - `WebFetchURLSourceOnly object`

          The tool filter variant under which only the named tools' results
          contribute.

        - `WebFetchURLSourceExcept object`

          The tool filter variant under which every result but the named
          tools' contributes.

      - `user_input: optional WebFetchURLSourceAll or WebFetchURLSourceNone`

        Whether URLs in user messages are fetchable: "all" or "none".

        - `WebFetchURLSourceAll object`

          The `url_sources` variant under which a source contributes in
          full: every result of the tool filter's source, or all user input.

        - `WebFetchURLSourceNone object`

          The `url_sources` variant under which a source contributes nothing:
          no result of the tool filter's source, or no user input.

  - `WebSearchTool20260209 object`

    - `type: "web_search_20260209"`

    - `name: "web_search"`

      Name of the tool.

      This is how the tool will be called by the model and in `tool_use` blocks.

    - `allowed_callers: optional array of "direct" or "code_execution_20250825" or "code_execution_20260120" or "code_execution_20260521"`

      - `"direct"`

      - `"code_execution_20250825"`

      - `"code_execution_20260120"`

      - `"code_execution_20260521"`

    - `allowed_domains: optional array of string or null`

      If provided, only these domains will be included in results. Cannot be used alongside `blocked_domains`.

    - `blocked_domains: optional array of string or null`

      If provided, these domains will never appear in results. Cannot be used alongside `allowed_domains`.

    - `cache_control: optional CacheControlEphemeral or null`

      Create a cache control breakpoint at this content block.

    - `defer_loading: optional boolean`

      If true, tool will not be included in initial system prompt. Only loaded when returned via tool_reference from tool search.

    - `max_uses: optional number or null`

      Maximum number of times the tool can be used in the API request.

      minimum: 1

    - `strict: optional boolean`

      When true, guarantees schema validation on tool names and inputs

    - `user_location: optional UserLocation or null`

      Parameters for the user's location. Used to provide more relevant search results.

  - `WebFetchTool20260209 object`

    - `type: "web_fetch_20260209"`

    - `name: "web_fetch"`

      Name of the tool.

      This is how the tool will be called by the model and in `tool_use` blocks.

    - `allowed_callers: optional array of "direct" or "code_execution_20250825" or "code_execution_20260120" or "code_execution_20260521"`

      - `"direct"`

      - `"code_execution_20250825"`

      - `"code_execution_20260120"`

      - `"code_execution_20260521"`

    - `allowed_domains: optional array of string or null`

      List of domains to allow fetching from

    - `blocked_domains: optional array of string or null`

      List of domains to block fetching from

    - `cache_control: optional CacheControlEphemeral or null`

      Create a cache control breakpoint at this content block.

    - `citations: optional CitationsConfigParam or null`

      Citations configuration for fetched documents. Citations are disabled by default.

    - `defer_loading: optional boolean`

      If true, tool will not be included in initial system prompt. Only loaded when returned via tool_reference from tool search.

    - `max_content_tokens: optional number or null`

      Maximum number of tokens used by including web page text content in the context. The limit is approximate and does not apply to binary content such as PDFs.

      minimum: 1

    - `max_uses: optional number or null`

      Maximum number of times the tool can be used in the API request.

      minimum: 1

    - `strict: optional boolean`

      When true, guarantees schema validation on tool names and inputs

    - `url_sources: optional WebFetchURLSources or null`

      Which sources contribute to the set of URLs the tool may fetch. Omitted means every source.

  - `WebFetchTool20260309 object`

    Web fetch tool with use_cache parameter for bypassing cached content.

    - `type: "web_fetch_20260309"`

    - `name: "web_fetch"`

      Name of the tool.

      This is how the tool will be called by the model and in `tool_use` blocks.

    - `allowed_callers: optional array of "direct" or "code_execution_20250825" or "code_execution_20260120" or "code_execution_20260521"`

      - `"direct"`

      - `"code_execution_20250825"`

      - `"code_execution_20260120"`

      - `"code_execution_20260521"`

    - `allowed_domains: optional array of string or null`

      List of domains to allow fetching from

    - `blocked_domains: optional array of string or null`

      List of domains to block fetching from

    - `cache_control: optional CacheControlEphemeral or null`

      Create a cache control breakpoint at this content block.

    - `citations: optional CitationsConfigParam or null`

      Citations configuration for fetched documents. Citations are disabled by default.

    - `defer_loading: optional boolean`

      If true, tool will not be included in initial system prompt. Only loaded when returned via tool_reference from tool search.

    - `max_content_tokens: optional number or null`

      Maximum number of tokens used by including web page text content in the context. The limit is approximate and does not apply to binary content such as PDFs.

      minimum: 1

    - `max_uses: optional number or null`

      Maximum number of times the tool can be used in the API request.

      minimum: 1

    - `strict: optional boolean`

      When true, guarantees schema validation on tool names and inputs

    - `url_sources: optional WebFetchURLSources or null`

      Which sources contribute to the set of URLs the tool may fetch. Omitted means every source.

    - `use_cache: optional boolean`

      Whether to use cached content. Set to false to bypass the cache and fetch fresh content. Only set to false when the user explicitly requests fresh content or when fetching rapidly-changing sources.

  - `WebSearchTool20260318 object`

    - `type: "web_search_20260318"`

    - `name: "web_search"`

      Name of the tool.

      This is how the tool will be called by the model and in `tool_use` blocks.

    - `allowed_callers: optional array of "direct" or "code_execution_20250825" or "code_execution_20260120" or "code_execution_20260521"`

      - `"direct"`

      - `"code_execution_20250825"`

      - `"code_execution_20260120"`

      - `"code_execution_20260521"`

    - `allowed_domains: optional array of string or null`

      If provided, only these domains will be included in results. Cannot be used alongside `blocked_domains`.

    - `blocked_domains: optional array of string or null`

      If provided, these domains will never appear in results. Cannot be used alongside `allowed_domains`.

    - `cache_control: optional CacheControlEphemeral or null`

      Create a cache control breakpoint at this content block.

    - `defer_loading: optional boolean`

      If true, tool will not be included in initial system prompt. Only loaded when returned via tool_reference from tool search.

    - `max_uses: optional number or null`

      Maximum number of times the tool can be used in the API request.

      minimum: 1

    - `response_inclusion: optional "full" or "excluded"`

      How this tool's result blocks appear in the API response when the result was consumed by a completed code_execution call in the same turn. 'full' returns the complete content (default). 'excluded' drops the nested server_tool_use and result block pair entirely. Results from direct calls, or from code_execution calls that paused before completing, are always returned in full so they can be sent back on the next turn.

      - `"full"`

      - `"excluded"`

    - `strict: optional boolean`

      When true, guarantees schema validation on tool names and inputs

    - `user_location: optional UserLocation or null`

      Parameters for the user's location. Used to provide more relevant search results.

  - `WebFetchTool20260318 object`

    - `type: "web_fetch_20260318"`

    - `name: "web_fetch"`

      Name of the tool.

      This is how the tool will be called by the model and in `tool_use` blocks.

    - `allowed_callers: optional array of "direct" or "code_execution_20250825" or "code_execution_20260120" or "code_execution_20260521"`

      - `"direct"`

      - `"code_execution_20250825"`

      - `"code_execution_20260120"`

      - `"code_execution_20260521"`

    - `allowed_domains: optional array of string or null`

      List of domains to allow fetching from

    - `blocked_domains: optional array of string or null`

      List of domains to block fetching from

    - `cache_control: optional CacheControlEphemeral or null`

      Create a cache control breakpoint at this content block.

    - `citations: optional CitationsConfigParam or null`

      Citations configuration for fetched documents. Citations are disabled by default.

    - `defer_loading: optional boolean`

      If true, tool will not be included in initial system prompt. Only loaded when returned via tool_reference from tool search.

    - `max_content_tokens: optional number or null`

      Maximum number of tokens used by including web page text content in the context. The limit is approximate and does not apply to binary content such as PDFs.

      minimum: 1

    - `max_uses: optional number or null`

      Maximum number of times the tool can be used in the API request.

      minimum: 1

    - `response_inclusion: optional "full" or "excluded"`

      How this tool's result blocks appear in the API response when the result was consumed by a completed code_execution call in the same turn. 'full' returns the complete content (default). 'excluded' drops the nested server_tool_use and result block pair entirely. Results from direct calls, or from code_execution calls that paused before completing, are always returned in full so they can be sent back on the next turn.

      - `"full"`

      - `"excluded"`

    - `strict: optional boolean`

      When true, guarantees schema validation on tool names and inputs

    - `url_sources: optional WebFetchURLSources or null`

      Which sources contribute to the set of URLs the tool may fetch. Omitted means every source.

    - `use_cache: optional boolean`

      Whether to use cached content. Set to false to bypass the cache and fetch fresh content. Only set to false when the user explicitly requests fresh content or when fetching rapidly-changing sources.

  - `ToolSearchToolBM25_20251119 object`

    - `type: "tool_search_tool_bm25_20251119" or "tool_search_tool_bm25"`

      - `"tool_search_tool_bm25_20251119"`

      - `"tool_search_tool_bm25"`

    - `name: "tool_search_tool_bm25"`

      Name of the tool.

      This is how the tool will be called by the model and in `tool_use` blocks.

    - `allowed_callers: optional array of "direct" or "code_execution_20250825" or "code_execution_20260120" or "code_execution_20260521"`

      - `"direct"`

      - `"code_execution_20250825"`

      - `"code_execution_20260120"`

      - `"code_execution_20260521"`

    - `cache_control: optional CacheControlEphemeral or null`

      Create a cache control breakpoint at this content block.

    - `defer_loading: optional boolean`

      If true, tool will not be included in initial system prompt. Only loaded when returned via tool_reference from tool search.

    - `strict: optional boolean`

      When true, guarantees schema validation on tool names and inputs

  - `ToolSearchToolRegex20251119 object`

    - `type: "tool_search_tool_regex_20251119" or "tool_search_tool_regex"`

      - `"tool_search_tool_regex_20251119"`

      - `"tool_search_tool_regex"`

    - `name: "tool_search_tool_regex"`

      Name of the tool.

      This is how the tool will be called by the model and in `tool_use` blocks.

    - `allowed_callers: optional array of "direct" or "code_execution_20250825" or "code_execution_20260120" or "code_execution_20260521"`

      - `"direct"`

      - `"code_execution_20250825"`

      - `"code_execution_20260120"`

      - `"code_execution_20260521"`

    - `cache_control: optional CacheControlEphemeral or null`

      Create a cache control breakpoint at this content block.

    - `defer_loading: optional boolean`

      If true, tool will not be included in initial system prompt. Only loaded when returned via tool_reference from tool search.

    - `strict: optional boolean`

      When true, guarantees schema validation on tool names and inputs

  - `WaitTool20261101 object`

    The tool that the model calls when it has nothing to do until a running
    tool call has a result.

    Declare it from the first request of a conversation, so that `tools` does not
    change midway. A request must declare it once `messages` holds a `tool_result`
    whose `status` is `running`, or a later result for the same call.

    The API does not wait. After a `wait` call, send your next request when a
    result is ready, or when any `timeout_seconds` in the `wait` call's input or
    your `max_wait_seconds` has passed. In that request, answer the `wait` call
    with a `tool_result` of its own, and send each ready result as a `tool_result`
    with the `tool_use_id` of the call that it belongs to.

    - `type: "wait_20261101"`

    - `name: "wait"`

      Name of the tool.

      This is how the tool will be called by the model and in `tool_use` blocks.

    - `cache_control: optional CacheControlEphemeral or null`

      Create a cache control breakpoint at this content block.

    - `max_wait_seconds: optional number`

      The longest that one wait may last, in seconds. The model is told this limit. The API does not enforce it, so your code must end the wait.

      minimum: 1, maximum: 86400

## Returns

- `MessageTokensCount object`

  - `input_tokens: number`

    The total number of tokens across the provided list of messages, system prompt, and tools.

## Errors

Any method can also return the general [HTTP errors](https://platform.claude.com/docs/en/api/errors?sdk=http).

Each code below is the value of `error.details.error_code` in the response body.

- `available_tools_limit_exceeded` (HTTP status 400)

  The tools available after a message exceed a limit on their number or their size.

- `claude_code_key_creator_not_member` (HTTP status 400)

  The API key belongs to the Claude Code workspace, and the user who created it is no longer a member of the organization or of that workspace.

- `compaction_block_ambiguous` (HTTP status 400)

  `messages` holds more than one `compaction` block with content. Send only the block the conversation returned last.

- `compaction_block_misplaced` (HTTP status 400)

  The `compaction` block is not the first block of the conversation, or is in a `system` message.

- `compaction_content_mismatch` (HTTP status 400)

  The `compaction` block's `content` differs from the text its `signature` recorded.

- `compaction_nothing_to_summarize` (HTTP status 400)

  `messages` holds no `user` or `assistant` content to summarize or adopt.

- `compaction_signature_invalid` (HTTP status 400)

  The `compaction` block's `signature` does not verify.

- `compaction_tool_changes_mismatch` (HTTP status 400)

  The `compaction` block's `tool_changes` differs from what was returned with the block.

- `document_text_limit_exceeded` (HTTP status 400)

  The request's PDFs hold too much text, or its cited documents and web search results could be split into too many sentences. Send less text.

- `media_processing_failed` (HTTP status 400)

  The content of one or more images or documents in the request is corrupt, is not the kind of file that the block takes, or cannot be rendered. Replace or remove each block in `paths`, then retry. Token counting stops at the first PDF that fails, and then lists only that block.

- `organization_on_hold` (HTTP status 400)

  Anthropic has disabled the organization for trust and safety reasons. An organization disabled for any other reason, such as billing, does not get this code. `appeal_url`, when present, is where the organization can appeal.

- `organization_url_fetch_disabled` (HTTP status 400)

  Anthropic has turned off URL image and document sources, the `web_fetch` tool and `mcp_servers` for the organization, so the request cannot use them.

- `request_body_encoding_invalid` (HTTP status 400)

  The request body is not valid for its `Content-Encoding`.

- `request_body_encoding_unsupported` (HTTP status 400)

  The request's `Content-Encoding` is not supported.

- `request_json_values_limit_exceeded` (HTTP status 400)

  The request body holds more JSON values than the limit. Each string, number, boolean, null, array and object counts, at any depth; object keys do not. Send a request with fewer values.

- `tool_name_conflict` (HTTP status 400)

  A tool made available in `messages` takes a name that an available tool of another kind, or of another MCP server, already holds.

- `tool_reference_unresolved` (HTTP status 400)

  A tool change or MCP tool listing references a tool or MCP server that is not defined at that position in the conversation.

- `organization_media_urls_disabled` (HTTP status 403)

  An admin of the organization has turned off URL sources in the Console, so the request cannot give an image or document by URL.

- `request_body_too_large_after_decoding` (HTTP status 413)

  The compressed request body exceeds the request size limit once decoded.

- `enforced_spend_limit_reached` (HTTP status 429)

  The organization has crossed the monthly API usage threshold of its API tier.

- `compaction_unavailable` (HTTP status 529)

  The compaction could not be completed for a transient server reason. Retry the request.

## Example

```bash
curl https://api.anthropic.com/v1/messages/count_tokens \
    -H 'Content-Type: application/json' \
    -H 'anthropic-version: 2026-10-21' \
    -H "Authorization: Bearer $ANTHROPIC_API_KEY" \
    -d '{
          "messages": [
            {
              "content": "Hello, world",
              "role": "user"
            }
          ],
          "model": "claude-opus-5-5",
          "system": [
            {
              "text": "Today'\''s date is 2024-06-01.",
              "type": "text"
            }
          ],
          "thinking": {
            "type": "adaptive"
          },
          "tools": [
            {
              "input_schema": {
                "type": "object",
                "properties": {
                  "location": {
                    "description": "The city and state, e.g. San Francisco, CA",
                    "type": "string"
                  },
                  "unit": {
                    "description": "Unit for the output - one of (celsius, fahrenheit)",
                    "type": "string"
                  }
                },
                "required": [
                  "location"
                ]
              },
              "name": "name"
            }
          ]
        }'
```

### Response (200)

```json
{
  "input_tokens": 2095
}
```

## Example (Amazon Bedrock)

```bash
curl https://bedrock-mantle.$AWS_REGION.api.aws/anthropic/v1/messages/count_tokens \
    -H 'Content-Type: application/json' \
    -H 'anthropic-version: 2026-10-21' \
    --aws-sigv4 "aws:amz:$AWS_REGION:bedrock-mantle" \
    --user "$AWS_ACCESS_KEY_ID:$AWS_SECRET_ACCESS_KEY" \
    -H "x-amz-security-token: $AWS_SESSION_TOKEN" \
    -d '{
          "messages": [
            {
              "content": "Hello, world",
              "role": "user"
            }
          ],
          "model": "anthropic.claude-opus-5-5",
          "system": [
            {
              "text": "Today'\''s date is 2024-06-01.",
              "type": "text"
            }
          ],
          "thinking": {
            "type": "adaptive"
          },
          "tools": [
            {
              "input_schema": {
                "type": "object",
                "properties": {
                  "location": {
                    "description": "The city and state, e.g. San Francisco, CA",
                    "type": "string"
                  },
                  "unit": {
                    "description": "Unit for the output - one of (celsius, fahrenheit)",
                    "type": "string"
                  }
                },
                "required": [
                  "location"
                ]
              },
              "name": "name"
            }
          ]
        }'
```

## Example (Claude Platform on AWS)

```bash
curl https://aws-external-anthropic.$AWS_REGION.api.aws/v1/messages/count_tokens \
    -H 'Content-Type: application/json' \
    -H 'anthropic-version: 2026-10-21' \
    --aws-sigv4 "aws:amz:$AWS_REGION:aws-external-anthropic" \
    --user "$AWS_ACCESS_KEY_ID:$AWS_SECRET_ACCESS_KEY" \
    -H "x-amz-security-token: $AWS_SESSION_TOKEN" \
    -H "anthropic-workspace-id: $ANTHROPIC_AWS_WORKSPACE_ID" \
    -d '{
          "messages": [
            {
              "content": "Hello, world",
              "role": "user"
            }
          ],
          "model": "claude-opus-5-5",
          "system": [
            {
              "text": "Today'\''s date is 2024-06-01.",
              "type": "text"
            }
          ],
          "thinking": {
            "type": "adaptive"
          },
          "tools": [
            {
              "input_schema": {
                "type": "object",
                "properties": {
                  "location": {
                    "description": "The city and state, e.g. San Francisco, CA",
                    "type": "string"
                  },
                  "unit": {
                    "description": "Unit for the output - one of (celsius, fahrenheit)",
                    "type": "string"
                  }
                },
                "required": [
                  "location"
                ]
              },
              "name": "name"
            }
          ]
        }'
```

## Example (Google Cloud, Anthropic managed)

```bash
curl https://claude.googleapis.com/v1/projects/$ANTHROPIC_GOOGLE_CLOUD_PROJECT/locations/global/workspaces/$ANTHROPIC_GOOGLE_CLOUD_WORKSPACE_ID/invoke/v1/messages/count_tokens \
    -H 'Content-Type: application/json' \
    -H 'anthropic-version: 2026-10-21' \
    -H "Authorization: Bearer $(gcloud auth application-default print-access-token)" \
    -d '{
          "messages": [
            {
              "content": "Hello, world",
              "role": "user"
            }
          ],
          "model": "claude-opus-5-5",
          "system": [
            {
              "text": "Today'\''s date is 2024-06-01.",
              "type": "text"
            }
          ],
          "thinking": {
            "type": "adaptive"
          },
          "tools": [
            {
              "input_schema": {
                "type": "object",
                "properties": {
                  "location": {
                    "description": "The city and state, e.g. San Francisco, CA",
                    "type": "string"
                  },
                  "unit": {
                    "description": "Unit for the output - one of (celsius, fahrenheit)",
                    "type": "string"
                  }
                },
                "required": [
                  "location"
                ]
              },
              "name": "name"
            }
          ]
        }'
```

## Example (Microsoft Foundry)

```bash
curl https://$ANTHROPIC_FOUNDRY_RESOURCE.services.ai.azure.com/anthropic/v1/messages/count_tokens \
    -H 'Content-Type: application/json' \
    -H 'anthropic-version: 2026-10-21' \
    -H "api-key: $ANTHROPIC_FOUNDRY_API_KEY" \
    -d '{
          "messages": [
            {
              "content": "Hello, world",
              "role": "user"
            }
          ],
          "model": "claude-opus-5-5",
          "system": [
            {
              "text": "Today'\''s date is 2024-06-01.",
              "type": "text"
            }
          ],
          "thinking": {
            "type": "adaptive"
          },
          "tools": [
            {
              "input_schema": {
                "type": "object",
                "properties": {
                  "location": {
                    "description": "The city and state, e.g. San Francisco, CA",
                    "type": "string"
                  },
                  "unit": {
                    "description": "Unit for the output - one of (celsius, fahrenheit)",
                    "type": "string"
                  }
                },
                "required": [
                  "location"
                ]
              },
              "name": "name"
            }
          ]
        }'
```

## Example (Google Cloud, Google managed)

```bash
curl https://aiplatform.googleapis.com/v1/projects/$ANTHROPIC_VERTEX_PROJECT_ID/locations/global/publishers/anthropic/models/count-tokens:rawPredict \
    -H 'Content-Type: application/json' \
    -H "Authorization: Bearer $(gcloud auth application-default print-access-token)" \
    -d '{
          "anthropic_version": "2026-10-21",
          "model": "claude-opus-5-5",
          "messages": [
            {
              "content": "Hello, world",
              "role": "user"
            }
          ],
          "system": [
            {
              "text": "Today'\''s date is 2024-06-01.",
              "type": "text"
            }
          ],
          "thinking": {
            "type": "adaptive"
          },
          "tools": [
            {
              "input_schema": {
                "type": "object",
                "properties": {
                  "location": {
                    "description": "The city and state, e.g. San Francisco, CA",
                    "type": "string"
                  },
                  "unit": {
                    "description": "Unit for the output - one of (celsius, fahrenheit)",
                    "type": "string"
                  }
                },
                "required": [
                  "location"
                ]
              },
              "name": "name"
            }
          ]
        }'
```