---
title: Create a Message
url: https://platform.claude.com/docs/en/api/messages/create
---

# Create a Message

**POST** `/v1/messages`

Send a structured list of input messages with text and/or image content, and the model will generate the next message in the conversation.

The Messages API can be used for either single queries or stateless multi-turn conversations.

Learn more about the Messages API in our [user guide](https://platform.claude.com/docs/en/get-started?sdk=http)

## Headers

- `"anthropic-version": optional string`

  The version of the Claude API you want to use.

  Read more about versioning and our version history [here](https://platform.claude.com/docs/en/api/versioning?sdk=http).

- `"anthropic-user-profile-id": optional string`

  The user profile ID to attribute this request to. Use when acting on behalf of a party other than your organization.

- `"anthropic-workspace-id": optional string`

  Optional header to select the Workspace for this request. The value is a Workspace ID (for example, `wrkspc_011CZkZaBF1tNoB5wlCeusgy`).

  Only needed for credentials that can act on more than one Workspace. A credential that belongs to a specific Workspace may omit it; if sent, it must match that Workspace.

## Body parameters

- `max_tokens: number`

  The maximum number of tokens to generate before stopping.

  Note that our models may stop _before_ reaching this maximum. The limit applies to each call to the requested model. A request that uses server tools can call the model more than once, so `usage.output_tokens` can exceed `max_tokens`.

  Set to `0` to populate the [prompt cache](https://platform.claude.com/docs/en/build-with-claude/prompt-caching?sdk=http#pre-warming-the-cache) without generating a response.

  Different models have different maximum values for this parameter.  See [models](https://platform.claude.com/docs/en/about-claude/models/overview?sdk=http) for details.

  minimum: 0

- `messages: array of MessageParam`

  Input messages.

  Our models are trained to operate on alternating `user` and `assistant` conversational turns. When creating a new `Message`, you specify the prior conversational turns with the `messages` parameter, and the model then generates the next `Message` in the conversation. Consecutive `user` or `assistant` turns in your request will be combined into a single turn.

  Each input message must be an object with a `role` and `content`. You can specify a single `user`-role message, or you can include multiple `user` and `assistant` messages.

  If the final message uses the `assistant` role, the response content will continue immediately from the content in that message. This can be used to constrain part of the model's response. This is called prefill. On models that don't support prefill, creating a message that ends with a partial `assistant` response returns a 400 error. See [Prefill not supported](https://platform.claude.com/docs/en/api/errors?sdk=http#prefill-not-supported).

  Example with a single `user` message:

  ```json
  [{"role": "user", "content": "Hello, Claude"}]
  ```

  Example with multiple conversational turns:

  ```json
  [
    {"role": "user", "content": "Hello there."},
    {"role": "assistant", "content": "Hi, I'm Claude. How can I help you?"},
    {"role": "user", "content": "Can you explain LLMs in plain English?"},
  ]
  ```

  Example with a partially-filled response from Claude, for models that support prefill:

  ```json
  [
    {"role": "user", "content": "What's the Greek name for Sun? (A) Sol (B) Helios (C) Sun"},
    {"role": "assistant", "content": "The best answer is ("},
  ]
  ```

  Each input message `content` may be either a single `string` or an array of content blocks, where each block has a specific `type`. Using a `string` for `content` is shorthand for an array of one content block of type `"text"`. The following input messages are equivalent:

  ```json
  {"role": "user", "content": "Hello, Claude"}
  ```

  ```json
  {"role": "user", "content": [{"type": "text", "text": "Hello, Claude"}]}
  ```

  See [input examples](https://platform.claude.com/docs/en/build-with-claude/working-with-messages?sdk=http).

  Note that if you want to include a [system prompt](https://platform.claude.com/docs/en/build-with-claude/prompt-engineering/claude-prompting-best-practices?sdk=http#give-claude-a-role), you can use the top-level `system` parameter.

  There is a limit of 100,000 messages in a single request.

  - `UserMessageParam object`

    - `content: MessageContentParam`

      - `string`

      - `array of ContentBlockParam`

        - `TextBlockParam object`

          - `type: "text"`

          - `text: string`

            minLength: 1

          - `cache_control: optional CacheControlEphemeral or null`

            Create a cache control breakpoint at this content block.

            - `type: "ephemeral"`

            - `ttl: optional "5m" or "1h"`

              The time-to-live for the cache control breakpoint.

              This may be one the following values:

              - `5m`: 5 minutes
              - `1h`: 1 hour

              Defaults to `5m`. See [prompt caching pricing](https://platform.claude.com/docs/en/build-with-claude/prompt-caching?sdk=http) for details.

              - `"5m"`

              - `"1h"`

          - `citations: optional array of TextCitationParam or null`

            - `CitationCharLocationParam object`

              - `type: "char_location"`

              - `cited_text: string`

              - `document_index: number`

                minimum: 0

              - `document_title: string or null`

                minLength: 1, maxLength: 500

              - `end_char_index: number`

              - `start_char_index: number`

                minimum: 0

            - `CitationPageLocationParam object`

              - `type: "page_location"`

              - `cited_text: string`

              - `document_index: number`

                minimum: 0

              - `document_title: string or null`

                minLength: 1, maxLength: 500

              - `end_page_number: number`

              - `start_page_number: number`

                minimum: 1

            - `CitationContentBlockLocationParam object`

              - `type: "content_block_location"`

              - `cited_text: string`

                The full text of the cited block range, concatenated.

                Always equals the contents of `content[start_block_index:end_block_index]` joined together. The text block is the minimal citable unit; this field is never a substring of a single block. Not counted toward output tokens, and not counted toward input tokens when sent back in subsequent turns.

              - `document_index: number`

                minimum: 0

              - `document_title: string or null`

                minLength: 1, maxLength: 500

              - `end_block_index: number`

                Exclusive 0-based end index of the cited block range in the source's `content` array.

                Always greater than `start_block_index`; a single-block citation has `end_block_index = start_block_index + 1`.

              - `start_block_index: number`

                0-based index of the first cited block in the source's `content` array.

                minimum: 0

            - `CitationWebSearchResultLocationParam object`

              - `type: "web_search_result_location"`

              - `cited_text: string`

              - `encrypted_index: string`

              - `title: string or null`

                minLength: 1, maxLength: 512

              - `url: string`

                minLength: 1

            - `CitationSearchResultLocationParam object`

              - `type: "search_result_location"`

              - `cited_text: string`

                The full text of the cited block range, concatenated.

                Always equals the contents of `content[start_block_index:end_block_index]` joined together. The text block is the minimal citable unit; this field is never a substring of a single block. Not counted toward output tokens, and not counted toward input tokens when sent back in subsequent turns.

              - `end_block_index: number`

                Exclusive 0-based end index of the cited block range in the source's `content` array.

                Always greater than `start_block_index`; a single-block citation has `end_block_index = start_block_index + 1`.

              - `search_result_index: number`

                0-based index of the cited search result among all `search_result` content blocks in the request, in the order they appear across messages and tool results.

                Counted separately from `document_index`; server-side web search results are not included in this count.

                minimum: 0

              - `source: string`

              - `start_block_index: number`

                0-based index of the first cited block in the source's `content` array.

                minimum: 0

              - `title: string or null`

        - `ImageBlockParam object`

          - `type: "image"`

          - `source: Base64ImageSource or URLImageSource or FileImageSource`

            - `Base64ImageSource object`

              - `type: "base64"`

              - `data: string`

                format: byte

              - `media_type: "image/jpeg" or "image/png" or "image/gif" or "image/webp"`

                - `"image/jpeg"`

                - `"image/png"`

                - `"image/gif"`

                - `"image/webp"`

            - `URLImageSource object`

              - `type: "url"`

              - `url: string`

            - `FileImageSource object`

              - `type: "file"`

              - `file_id: string`

          - `cache_control: optional CacheControlEphemeral or null`

            Create a cache control breakpoint at this content block.

          - `transformations: optional ImageTransformationsParam or null`

            Configures the transformations the server applies to this image before the model observes it. Each key names a condition the server transforms images for; its value selects the transformation applied. Omitted keys keep their default behavior, and an empty object is equivalent to omitting the field.

            - `oversized_image: optional "downsize" or "error"`

              What the server does when this image exceeds the model's maximum image size. `"downsize"` (the default) scales the image down to fit, which changes the dimensions the model observes without telling you. `"error"` instead rejects the request with a 400 error naming the image's dimensions and the largest dimensions that fit, so you can scale the image deliberately — your image is never silently scaled down.

              - `"downsize"`

              - `"error"`

        - `DocumentBlockParam object`

          - `type: "document"`

          - `source: Base64PDFSource or PlainTextSource or ContentBlockSource or 2 more`

            - `Base64PDFSource object`

              - `type: "base64"`

              - `data: string`

                format: byte

              - `media_type: "application/pdf"`

            - `PlainTextSource object`

              - `type: "text"`

              - `data: string`

              - `media_type: "text/plain"`

            - `ContentBlockSource object`

              - `type: "content"`

              - `content: string or array of ContentBlockSourceContent`

                - `string`

                - `ContentBlockSourceContent = array of ContentBlockSourceContent`

                  - `TextBlockParam object`

                  - `ImageBlockParam object`

            - `URLPDFSource object`

              - `type: "url"`

              - `url: string`

            - `FileDocumentSource object`

              - `type: "file"`

              - `file_id: string`

          - `cache_control: optional CacheControlEphemeral or null`

            Create a cache control breakpoint at this content block.

          - `citations: optional CitationsConfigParam or null`

            - `enabled: optional boolean`

          - `context: optional string or null`

            minLength: 1

          - `title: optional string or null`

            minLength: 1, maxLength: 500

        - `SearchResultBlockParam object`

          - `type: "search_result"`

          - `content: array of TextBlockParam`

            - `type: "text"`

            - `text: string`

              minLength: 1

            - `cache_control: optional CacheControlEphemeral or null`

              Create a cache control breakpoint at this content block.

            - `citations: optional array of TextCitationParam or null`

          - `source: string`

          - `title: string`

          - `cache_control: optional CacheControlEphemeral or null`

            Create a cache control breakpoint at this content block.

          - `citations: optional CitationsConfigParam`

        - `ThinkingBlockParam object`

          - `type: "thinking"`

          - `signature: string`

            The `signature` value of this thinking block, exactly as returned by the API in a previous response. Used to verify that the block was generated by Claude.

            Thinking blocks must be passed back unmodified and in their original order; a modified block results in a 400 `invalid_request_error`.

          - `thinking: string`

            The `thinking` text of this block as returned by the API.

        - `RedactedThinkingBlockParam object`

          - `type: "redacted_thinking"`

          - `data: string`

            The `data` value of this redacted thinking block, exactly as returned by the API in a previous response. Opaque and encrypted; pass it back unchanged.

        - `ToolUseBlockParam object`

          - `type: "tool_use"`

          - `id: string`

            pattern: ^[a-zA-Z0-9_-]+$

          - `input: map[unknown]`

          - `name: string`

            minLength: 1, maxLength: 200

          - `cache_control: optional CacheControlEphemeral or null`

            Create a cache control breakpoint at this content block.

          - `caller: optional DirectCaller or ServerToolCaller or ServerToolCaller20260120`

            - `DirectCaller object`

              Tool invocation directly from the model.

              - `type: "direct"`

            - `ServerToolCaller object`

              Tool invocation generated by a server-side tool.

              - `type: "code_execution_20250825"`

              - `tool_id: string`

                pattern: ^srvtoolu_[a-zA-Z0-9_]+$

            - `ServerToolCaller20260120 object`

              - `type: "code_execution_20260120"`

              - `tool_id: string`

                pattern: ^srvtoolu_[a-zA-Z0-9_]+$

          - `toolset_name: optional string or null`

            For a toolset member tool_use, the toolset family this member belongs to.

            minLength: 1, maxLength: 64, pattern: ^[a-zA-Z0-9_-]+$

        - `ToolResultBlockParam object`

          - `type: "tool_result"`

          - `tool_use_id: string`

            pattern: ^[a-zA-Z0-9_-]+$

          - `cache_control: optional CacheControlEphemeral or null`

            Create a cache control breakpoint at this content block.

          - `content: optional string or array of TextBlockParam or ImageBlockParam or SearchResultBlockParam or 3 more`

            - `string`

            - `array of TextBlockParam or ImageBlockParam or SearchResultBlockParam or 3 more`

              - `TextBlockParam object`

              - `ImageBlockParam object`

              - `SearchResultBlockParam object`

              - `DocumentBlockParam object`

              - `ToolReferenceBlockParam object`

                Tool reference block that can be included in tool_result content.

                - `type: "tool_reference"`

                - `tool_name: string`

                  minLength: 1, maxLength: 256, pattern: ^[a-zA-Z0-9_-]{1,256}$

                - `cache_control: optional CacheControlEphemeral or null`

                  Create a cache control breakpoint at this content block.

              - `BrowserStateBlockParam object`

                The caller's browser state after a browser toolset member call —
                the full inventory of open tabs, which tab is active, and any side
                effects (tabs opened, download state changes) the call produced.

                At most one per `tool_result`, only on a non-error result answering a
                browser toolset member `tool_use`. The server renders the
                model-visible text from it; the model never sees the raw fields.

                - `type: "browser_state"`

                - `tabs: array of BrowserStateTabEntry`

                  All tabs open in the browser after this call — the full inventory, not a delta. May be empty. Whenever non-empty, exactly one entry carries `active: true`.

                  maxItems: 100

                  - `tab_id: string`

                    The caller-assigned identifier for this tab, unique within the inventory.

                    minLength: 1, maxLength: 4096, pattern: ^[^\x00-\x1f\x7f-\x9f\u2028\u2029]*$

                  - `title: string`

                    The title of the page the tab is showing. May be empty.

                    maxLength: 4096, pattern: ^[^\x00-\x1f\x7f-\x9f\u2028\u2029]*$

                  - `url: string`

                    The URL of the page the tab is showing. May be empty.

                    maxLength: 4096, pattern: ^[^\x00-\x1f\x7f-\x9f\u2028\u2029]*$

                  - `active: optional boolean`

                    Whether this tab is the active tab after this call. Whenever `tabs` is non-empty, exactly one entry is marked `active: true`.

                - `cache_control: optional CacheControlEphemeral or null`

                  Create a cache control breakpoint at this content block.

                - `state_changes: optional array of BrowserStateChange or null`

                  Tabs opened and download state changes during this call. "Nothing to report" is expressed by omitting the field, never by an empty list.

                  minItems: 1, maxItems: 200

                  - `BrowserStateChangeTabOpened object`

                    A tab this call's execution opened that remains open at its end —
                    the creation delta of the `tabs` inventory, not an event log.

                    Carries only the `tab_id`; the tab's `title` and `url` live on its
                    `tabs` entry, which must include the same `tab_id`. A tab opened
                    during a failed call gets no deferred `tab_opened`; it simply appears
                    in the next result's `tabs` inventory.

                    - `type: "tab_opened"`

                    - `tab_id: string`

                      The `tab_id` of the opened tab, present in `tabs`.

                      minLength: 1, maxLength: 4096, pattern: ^[^\x00-\x1f\x7f-\x9f\u2028\u2029]*$

                  - `BrowserStateChangeDownloadStarted object`

                    A file download that started during this call.

                    - `type: "download_started"`

                    - `download_id: string`

                      The caller-assigned identifier for this download, stable across the state changes reporting it.

                      minLength: 1, maxLength: 4096, pattern: ^[^\x00-\x1f\x7f-\x9f\u2028\u2029]*$

                    - `url: string`

                      The final post-redirect URL the download was served from.

                      maxLength: 4096, pattern: ^[^\x00-\x1f\x7f-\x9f\u2028\u2029]*$

                  - `BrowserStateChangeDownloadCompleted object`

                    A file download that finished during this call, reported with the
                    same `download_id` as its `download_started` — or without a prior
                    `download_started`, when the download finished during the call that
                    started it (at most one state change per `download_id` per result).

                    - `type: "download_completed"`

                    - `download_id: string`

                      The caller-assigned identifier for this download, stable across the state changes reporting it.

                      minLength: 1, maxLength: 4096, pattern: ^[^\x00-\x1f\x7f-\x9f\u2028\u2029]*$

                    - `url: string`

                      The final post-redirect URL the download was served from.

                      maxLength: 4096, pattern: ^[^\x00-\x1f\x7f-\x9f\u2028\u2029]*$

                    - `path: optional string or null`

                      Where the executor saved the file, on the executor's filesystem. Only included when another tool in the same environment can read the file at that path.

                      maxLength: 4096, pattern: ^[^\x00-\x1f\x7f-\x9f\u2028\u2029]*$

                    - `size_bytes: optional number or null`

                      The completed download's size.

                      minimum: 0

                  - `BrowserStateChangeDownloadFailed object`

                    A file download that failed — or was cancelled — during this call.

                    - `type: "download_failed"`

                    - `download_id: string`

                      The caller-assigned identifier for this download, stable across the state changes reporting it.

                      minLength: 1, maxLength: 4096, pattern: ^[^\x00-\x1f\x7f-\x9f\u2028\u2029]*$

                    - `url: string`

                      The final post-redirect URL the download was served from.

                      maxLength: 4096, pattern: ^[^\x00-\x1f\x7f-\x9f\u2028\u2029]*$

                    - `error: optional string or null`

                      The failure or cancellation detail, when known.

                      maxLength: 4096, pattern: ^[^\x00-\x1f\x7f-\x9f\u2028\u2029]*$

          - `is_error: optional boolean`

          - `status: optional "running" or "completed" or "failed"`

            The state of the tool call after this result. `running` keeps the call open, so that later `user` messages can send more results for it. `running` works only for a call to a custom tool that the request defines, and only when the model made that call directly, not from code execution. The request must then declare the `wait_20261101` tool. `completed` and `failed` end the call, and `failed` means the same as `is_error: true`. `status` and `is_error` cannot be sent together. Without `status`, the call ends as `failed` if `is_error` is true, and as `completed` otherwise.

            - `"running"`

            - `"completed"`

            - `"failed"`

          - `toolset_name: optional string or null`

            For a toolset member tool_result, the toolset family of the paired tool_use.

            minLength: 1, maxLength: 64, pattern: ^[a-zA-Z0-9_-]+$

        - `ServerToolUseBlockParam object`

          - `type: "server_tool_use"`

          - `id: string`

            pattern: ^srvtoolu_[a-zA-Z0-9_]+$

          - `input: map[unknown]`

          - `name: "web_search" or "web_fetch" or "code_execution" or 4 more`

            - `"web_search"`

            - `"web_fetch"`

            - `"code_execution"`

            - `"bash_code_execution"`

            - `"text_editor_code_execution"`

            - `"tool_search_tool_regex"`

            - `"tool_search_tool_bm25"`

          - `cache_control: optional CacheControlEphemeral or null`

            Create a cache control breakpoint at this content block.

          - `caller: optional DirectCaller or ServerToolCaller or ServerToolCaller20260120`

            - `DirectCaller object`

              Tool invocation directly from the model.

            - `ServerToolCaller object`

              Tool invocation generated by a server-side tool.

            - `ServerToolCaller20260120 object`

        - `WebSearchToolResultBlockParam object`

          - `type: "web_search_tool_result"`

          - `content: WebSearchToolResultBlockParamContent`

            - `WebSearchToolResultBlockItem = array of WebSearchResultBlockParam`

              - `type: "web_search_result"`

              - `encrypted_content: string`

              - `title: string`

              - `url: string`

              - `page_age: optional string or null`

            - `WebSearchToolRequestErrorObject object`

              - `type: "web_search_tool_result_error"`

              - `error_code: WebSearchToolResultErrorCode`

                - `"invalid_tool_input"`

                - `"unavailable"`

                - `"max_uses_exceeded"`

                - `"too_many_requests"`

                - `"query_too_long"`

                - `"request_too_large"`

          - `tool_use_id: string`

            pattern: ^srvtoolu_[a-zA-Z0-9_]+$

          - `cache_control: optional CacheControlEphemeral or null`

            Create a cache control breakpoint at this content block.

          - `caller: optional DirectCaller or ServerToolCaller or ServerToolCaller20260120`

            - `DirectCaller object`

              Tool invocation directly from the model.

            - `ServerToolCaller object`

              Tool invocation generated by a server-side tool.

            - `ServerToolCaller20260120 object`

        - `WebFetchToolResultBlockParam object`

          - `type: "web_fetch_tool_result"`

          - `content: WebFetchToolResultErrorBlockParam or WebFetchBlockParam`

            - `WebFetchToolResultErrorBlockParam object`

              - `type: "web_fetch_tool_result_error"`

              - `error_code: WebFetchToolResultErrorCode`

                - `"invalid_tool_input"`

                - `"url_too_long"`

                - `"url_not_allowed"`

                - `"url_not_in_prior_context"`

                - `"url_not_accessible"`

                - `"unsupported_content_type"`

                - `"too_many_requests"`

                - `"max_uses_exceeded"`

                - `"unavailable"`

                - `"content_too_large"`

            - `WebFetchBlockParam object`

              - `type: "web_fetch_result"`

              - `content: DocumentBlockParam`

              - `url: string`

                Fetched content URL

              - `retrieved_at: optional string or null`

                ISO 8601 timestamp when the content was retrieved

          - `tool_use_id: string`

            pattern: ^srvtoolu_[a-zA-Z0-9_]+$

          - `cache_control: optional CacheControlEphemeral or null`

            Create a cache control breakpoint at this content block.

          - `caller: optional DirectCaller or ServerToolCaller or ServerToolCaller20260120`

            - `DirectCaller object`

              Tool invocation directly from the model.

            - `ServerToolCaller object`

              Tool invocation generated by a server-side tool.

            - `ServerToolCaller20260120 object`

        - `CodeExecutionToolResultBlockParam object`

          - `type: "code_execution_tool_result"`

          - `content: CodeExecutionToolResultBlockParamContent`

            - `CodeExecutionToolResultErrorParam object`

              - `type: "code_execution_tool_result_error"`

              - `error_code: CodeExecutionToolResultErrorCode`

                - `"invalid_tool_input"`

                - `"unavailable"`

                - `"too_many_requests"`

                - `"execution_time_exceeded"`

            - `CodeExecutionResultBlockParam object`

              - `type: "code_execution_result"`

              - `content: array of CodeExecutionOutputBlockParam`

                - `type: "code_execution_output"`

                - `file_id: string`

              - `return_code: number`

              - `stderr: string`

              - `stdout: string`

            - `EncryptedCodeExecutionResultBlockParam object`

              The output and exit code of Python code that Claude ran with the code execution tool, with standard output in encrypted form, sent back in a later request.

              - `type: "encrypted_code_execution_result"`

              - `content: array of CodeExecutionOutputBlockParam`

                - `type: "code_execution_output"`

                - `file_id: string`

              - `encrypted_stdout: string`

              - `return_code: number`

              - `stderr: string`

          - `tool_use_id: string`

            pattern: ^srvtoolu_[a-zA-Z0-9_]+$

          - `cache_control: optional CacheControlEphemeral or null`

            Create a cache control breakpoint at this content block.

        - `BashCodeExecutionToolResultBlockParam object`

          - `type: "bash_code_execution_tool_result"`

          - `content: BashCodeExecutionToolResultErrorParam or BashCodeExecutionResultBlockParam`

            - `BashCodeExecutionToolResultErrorParam object`

              - `type: "bash_code_execution_tool_result_error"`

              - `error_code: BashCodeExecutionToolResultErrorCode`

                - `"invalid_tool_input"`

                - `"unavailable"`

                - `"too_many_requests"`

                - `"execution_time_exceeded"`

                - `"output_file_too_large"`

            - `BashCodeExecutionResultBlockParam object`

              - `type: "bash_code_execution_result"`

              - `content: array of BashCodeExecutionOutputBlockParam`

                - `type: "bash_code_execution_output"`

                - `file_id: string`

              - `return_code: number`

              - `stderr: string`

              - `stdout: string`

          - `tool_use_id: string`

            pattern: ^srvtoolu_[a-zA-Z0-9_]+$

          - `cache_control: optional CacheControlEphemeral or null`

            Create a cache control breakpoint at this content block.

        - `TextEditorCodeExecutionToolResultBlockParam object`

          - `type: "text_editor_code_execution_tool_result"`

          - `content: TextEditorCodeExecutionToolResultErrorParam or TextEditorCodeExecutionViewResultBlockParam or TextEditorCodeExecutionCreateResultBlockParam or TextEditorCodeExecutionStrReplaceResultBlockParam`

            - `TextEditorCodeExecutionToolResultErrorParam object`

              - `type: "text_editor_code_execution_tool_result_error"`

              - `error_code: TextEditorCodeExecutionToolResultErrorCode`

                - `"invalid_tool_input"`

                - `"unavailable"`

                - `"too_many_requests"`

                - `"execution_time_exceeded"`

                - `"file_not_found"`

              - `error_message: optional string or null`

            - `TextEditorCodeExecutionViewResultBlockParam object`

              - `type: "text_editor_code_execution_view_result"`

              - `content: string`

              - `file_type: "text" or "image" or "pdf"`

                - `"text"`

                - `"image"`

                - `"pdf"`

              - `num_lines: optional number or null`

              - `start_line: optional number or null`

              - `total_lines: optional number or null`

            - `TextEditorCodeExecutionCreateResultBlockParam object`

              - `type: "text_editor_code_execution_create_result"`

              - `is_file_update: boolean`

            - `TextEditorCodeExecutionStrReplaceResultBlockParam object`

              - `type: "text_editor_code_execution_str_replace_result"`

              - `lines: optional array of string or null`

              - `new_lines: optional number or null`

              - `new_start: optional number or null`

              - `old_lines: optional number or null`

              - `old_start: optional number or null`

          - `tool_use_id: string`

            pattern: ^srvtoolu_[a-zA-Z0-9_]+$

          - `cache_control: optional CacheControlEphemeral or null`

            Create a cache control breakpoint at this content block.

        - `ToolSearchToolResultBlockParam object`

          - `type: "tool_search_tool_result"`

          - `content: ToolSearchToolResultErrorParam or ToolSearchToolSearchResultBlockParam`

            - `ToolSearchToolResultErrorParam object`

              - `type: "tool_search_tool_result_error"`

              - `error_code: ToolSearchToolResultErrorCode`

                - `"invalid_tool_input"`

                - `"unavailable"`

                - `"too_many_requests"`

                - `"execution_time_exceeded"`

              - `error_message: optional string or null`

            - `ToolSearchToolSearchResultBlockParam object`

              - `type: "tool_search_tool_search_result"`

              - `tool_references: array of ToolReferenceBlockParam`

                - `type: "tool_reference"`

                - `tool_name: string`

                  minLength: 1, maxLength: 256, pattern: ^[a-zA-Z0-9_-]{1,256}$

                - `cache_control: optional CacheControlEphemeral or null`

                  Create a cache control breakpoint at this content block.

          - `tool_use_id: string`

            pattern: ^srvtoolu_[a-zA-Z0-9_]+$

          - `cache_control: optional CacheControlEphemeral or null`

            Create a cache control breakpoint at this content block.

        - `ContainerUploadBlockParam object`

          A content block that represents a file to be uploaded to the container
          Files uploaded via this block will be available in the container's input directory.

          - `type: "container_upload"`

          - `file_id: string`

          - `cache_control: optional CacheControlEphemeral or null`

            Create a cache control breakpoint at this content block.

    - `role: "user"`

  - `AssistantMessageParam object`

    - `content: MessageContentParam`

    - `role: "assistant"`

  - `SystemMessageParam object`

    - `content: string or array of TextBlockParam`

      - `string`

      - `Blocks = array of TextBlockParam`

        - `type: "text"`

        - `text: string`

          minLength: 1

        - `cache_control: optional CacheControlEphemeral or null`

          Create a cache control breakpoint at this content block.

        - `citations: optional array of TextCitationParam or null`

    - `role: "system"`

- `model: Model`

  The model that will complete your prompt.

  See [models](https://docs.anthropic.com/en/docs/models-overview) for additional details and options.

  - `"claude-opus-5-6"`

    Powerful intelligence for coding, knowledge work, and long-running agents

  - `"claude-sonnet-5-6"`

    Efficient model for coding and agents

  - `"claude-fable-5-2"`

    Built for the most ambitious work in coding, enterprise workflows, and the sciences

  - `"claude-mythos-5-2"`

    Built for the most demanding cybersecurity and life sciences research, available through verification programs

  - `"claude-haiku-5-5"`

    Fastest model for high-volume, real-time tasks

  - `"claude-sonnet-5-5"`

    Efficient model for coding and agents

  - `"claude-fable-5-1"`

    Frontier intelligence for ambitious tasks across coding, scientific discovery, and enterprise workflows

  - `"claude-opus-5-5"`

    Powerful intelligence for coding, knowledge work, and long-running agents

  - `"claude-mythos-5-1"`

    Our most capable model for cybersecurity and biology research, available through trusted access programs

  - `"claude-sonnet-5"`

    Efficient model for coding and agents

  - `"claude-fable-5"`

    Next generation of intelligence for the hardest knowledge work and coding problems

  - `"claude-mythos-5"`

    Most capable model for cybersecurity and biology research

  - `"claude-opus-5"`

    Powerful intelligence for long-running agents and coding

  - `"claude-opus-4-8"`

    Powerful intelligence for long-running agents and coding

  - `"claude-opus-4-7"`

    Powerful intelligence for long-running agents and coding

  - `"claude-opus-4-6"`

    Powerful intelligence for long-running agents and coding

  - `"claude-sonnet-4-6"`

    Best combination of speed and intelligence

  - `"claude-haiku-4-5"`

  - `"claude-haiku-4-5-20251001"`

  - `"claude-opus-4-5"`

    **Deprecated**: Will reach end-of-life on January 22, 2027. Please migrate to claude-opus-5-5. Visit https://docs.anthropic.com/en/docs/resources/model-deprecations for more information.

    Powerful intelligence for long-running agents and coding

  - `"claude-opus-4-5-20251101"`

    **Deprecated**: Will reach end-of-life on January 22, 2027. Please migrate to claude-opus-5-5. Visit https://docs.anthropic.com/en/docs/resources/model-deprecations for more information.

    Powerful intelligence for long-running agents and coding

  - `string`

- `cache_control: optional CacheControlEphemeral or null`

  Top-level cache control automatically applies a cache_control marker to the last cacheable block in the request.

- `container: optional MessageCreateParamsContainer or null`

  Container identifier for reuse across requests.

  - `ContainerParams object`

    Container parameters with skills to be loaded.

    - `id: optional string or null`

      Container id

    - `skills: optional array of SkillParams or null`

      List of skills to load in the container

      maxItems: 20

      - `type: "anthropic" or "custom"`

        Type of skill - either 'anthropic' (built-in) or 'custom' (user-defined)

        - `"anthropic"`

        - `"custom"`

      - `skill_id: string`

        Skill ID

        minLength: 1, maxLength: 64

      - `version: optional string`

        Skill version or 'latest' for most recent version

        minLength: 1, maxLength: 64

  - `string`

- `diagnostics: optional DiagnosticsParam or null`

  Request-level diagnostics. Supply `previous_message_id` to have the response include `diagnostics.cache_miss_reason` explaining any prompt-cache divergence from that prior request.

  - `previous_message_id: optional string or null`

    The `id` (`msg_...`) from this client's previous /v1/messages response. The server compares that request's prompt fingerprint against this one and returns `diagnostics.cache_miss_reason` when the prompt-cache prefix could not be reused. Pass `null` on the first turn to opt in without a prior message to compare.

    maxLength: 256

- `inference_geo: optional string or null`

  Specifies the geographic region for inference processing. If not specified, the workspace's `default_inference_geo` is used.

- `metadata: optional Metadata`

  An object describing metadata about the request.

  - `user_id: optional string or null`

    An external identifier for the user who is associated with the request.

    This should be a uuid, hash value, or other opaque identifier. Anthropic may use this id to help detect abuse. Do not include any identifying information such as name, email address, or phone number.

    maxLength: 512

- `output_config: optional OutputConfig`

  Configuration options for the model's output, such as the output format.

  - `effort: optional "low" or "medium" or "high" or 2 more or null`

    How much effort the model should put into its response. Higher effort levels may result in more thorough analysis but take longer.

    Valid values are `low`, `medium`, `high`, `xhigh`, or `max`.

    - `"low"`

    - `"medium"`

    - `"high"`

    - `"xhigh"`

    - `"max"`

  - `format: optional JSONOutputFormat or null`

    A schema to specify Claude's output format in responses. See [structured outputs](https://platform.claude.com/docs/en/build-with-claude/structured-outputs?sdk=http)

    - `type: "json_schema"`

    - `schema: map[unknown]`

      The JSON schema of the format

- `service_tier: optional "auto" or "standard_only"`

  Determines whether to use priority capacity (if available) or standard capacity for this request.

  Anthropic offers different levels of service for your API requests. See [service-tiers](https://platform.claude.com/docs/en/api/service-tiers?sdk=http) for details.

  - `"auto"`

  - `"standard_only"`

- `speed: optional "standard" or "fast" or null`

  The inference speed mode for this request. `"fast"` enables high output-tokens-per-second inference.

  Some models require the `fast-mode-2026-02-01` beta header when `speed` is `"fast"`. See [fast mode](https://platform.claude.com/docs/en/build-with-claude/fast-mode?sdk=http) for which models.

  - `"standard"`

  - `"fast"`

- `stop_sequences: optional array of string`

  Custom text sequences that will cause the model to stop generating.

  Our models will normally stop when they have naturally completed their turn, which will result in a response `stop_reason` of `"end_turn"`.

  If you want the model to stop generating when it encounters custom strings of text, you can use the `stop_sequences` parameter. If the model encounters one of the custom sequences, the response `stop_reason` value will be `"stop_sequence"` and the response `stop_sequence` value will contain the matched stop sequence.

- `stream: optional boolean`

  Whether to incrementally stream the response using server-sent events. When `true`, SDKs return a raw event stream.

  In the TypeScript, Python and Ruby SDKs, the recommended way to stream is `messages.stream()`. It sets `stream` for you and accumulates the events into the final message. See [Streaming with SDKs](https://platform.claude.com/docs/en/build-with-claude/streaming?sdk=http#streaming-with-sdks) for an example in each language.

- `system: optional string or array of TextBlockParam`

  System prompt.

  A system prompt is a way of providing context and instructions to Claude, such as specifying a particular goal or role. See our [guide to system prompts](https://platform.claude.com/docs/en/build-with-claude/prompt-engineering/claude-prompting-best-practices?sdk=http#give-claude-a-role).

  - `string`

  - `array of TextBlockParam`

    - `type: "text"`

    - `text: string`

      minLength: 1

    - `cache_control: optional CacheControlEphemeral or null`

      Create a cache control breakpoint at this content block.

    - `citations: optional array of TextCitationParam or null`

- `thinking: optional ThinkingConfigParam`

  Configuration for Claude's thinking.

  With `{"type": "adaptive"}`, Claude decides when and how much to think. With `{"type": "enabled"}` (manual extended thinking), you set a `budget_tokens` of at least 1,024. Thinking tokens count toward your `max_tokens` limit.

  Which `type` values are accepted, and what happens when you omit `thinking`, depend on the model. See [thinking](https://platform.claude.com/docs/en/build-with-claude/thinking?sdk=http#configuring-thinking) for each model's behavior.

  - `ThinkingConfigEnabled object`

    - `type: "enabled"`

    - `budget_tokens: number`

      Determines how many tokens Claude can use for its internal reasoning process. Larger budgets can enable more thorough analysis for complex problems, improving response quality.

      Must be ≥1024 and less than `max_tokens`.

      See [extended thinking](https://platform.claude.com/docs/en/build-with-claude/extended-thinking?sdk=http) for details.

      minimum: 1024

    - `display: optional "summarized" or "omitted" or null`

      Controls how thinking content appears in the response. When set to `summarized`, thinking is returned normally. When set to `omitted`, thinking content is redacted but a signature is returned for multi-turn continuity. The default depends on the model; see [Controlling thinking display](https://platform.claude.com/docs/en/build-with-claude/thinking?sdk=http#controlling-thinking-display).

      - `"summarized"`

      - `"omitted"`

  - `ThinkingConfigDisabled object`

    - `type: "disabled"`

  - `ThinkingConfigBetweenTools object`

    - `type: "between_tools"`

  - `ThinkingConfigAdaptive object`

    - `type: "adaptive"`

    - `display: optional "summarized" or "omitted" or null`

      Controls how thinking content appears in the response. When set to `summarized`, thinking is returned normally. When set to `omitted`, thinking content is redacted but a signature is returned for multi-turn continuity. The default depends on the model; see [Controlling thinking display](https://platform.claude.com/docs/en/build-with-claude/thinking?sdk=http#controlling-thinking-display).

      - `"summarized"`

      - `"omitted"`

- `tool_choice: optional ToolChoice`

  How the model should use the provided tools. The model can use a specific tool, any available tool, decide by itself, or not use tools at all.

  - `ToolChoiceAuto object`

    The model will automatically decide whether to use tools.

    - `type: "auto"`

    - `disable_parallel_tool_use: optional boolean`

      Whether to disable parallel tool use.

      Defaults to `false`. If set to `true`, the model will output at most one tool use.

  - `ToolChoiceAny object`

    The model will use any available tools.

    - `type: "any"`

    - `disable_parallel_tool_use: optional boolean`

      Whether to disable parallel tool use.

      Defaults to `false`. If set to `true`, the model will output exactly one tool use.

  - `ToolChoiceTool object`

    The model will use the specified tool with `tool_choice.name`.

    - `type: "tool"`

    - `name: string`

      The name of the tool to use.

    - `disable_parallel_tool_use: optional boolean`

      Whether to disable parallel tool use.

      Defaults to `false`. If set to `true`, the model will output exactly one tool use.

  - `ToolChoiceNone object`

    The model will not be allowed to use tools.

    - `type: "none"`

- `tools: optional array of ToolUnion`

  Definitions of tools that the model may use.

  If you include `tools` in your API request, the model may return `tool_use` content blocks that represent the model's use of those tools. You can then run those tools using the tool input generated by the model and then optionally return results back to the model using `tool_result` content blocks.

  There are two types of tools: **client tools** and **server tools**. The behavior described below applies to client tools. For [server tools](https://platform.claude.com/docs/en/agents-and-tools/tool-use/server-tools?sdk=http), see their individual documentation as each has its own behavior (e.g., the [web search tool](https://platform.claude.com/docs/en/agents-and-tools/tool-use/web-search-tool?sdk=http)).

  Each tool definition includes:

  * `name`: Name of the tool.
  * `description`: Optional, but strongly-recommended description of the tool.
  * `input_schema`: [JSON schema](https://json-schema.org/draft/2020-12) for the tool `input` shape that the model will produce in `tool_use` output content blocks.

  For example, if you defined `tools` as:

  ```json
  [
    {
      "name": "get_stock_price",
      "description": "Get the current stock price for a given ticker symbol.",
      "input_schema": {
        "type": "object",
        "properties": {
          "ticker": {
            "type": "string",
            "description": "The stock ticker symbol, e.g. AAPL for Apple Inc."
          }
        },
        "required": ["ticker"]
      }
    }
  ]
  ```

  And then asked the model "What's the S&P 500 at today?", the model might produce `tool_use` content blocks in the response like this:

  ```json
  [
    {
      "type": "tool_use",
      "id": "toolu_01D7FLrfh4GYq7yT1ULFeyMV",
      "name": "get_stock_price",
      "input": { "ticker": "^GSPC" }
    }
  ]
  ```

  You might then run your `get_stock_price` tool with `{"ticker": "^GSPC"}` as an input, and return the following back to the model in a subsequent `user` message:

  ```json
  [
    {
      "type": "tool_result",
      "tool_use_id": "toolu_01D7FLrfh4GYq7yT1ULFeyMV",
      "content": "259.75 USD"
    }
  ]
  ```

  Tools can be used for workflows that include running client-side tools and functions, or more generally whenever you want the model to produce a particular JSON structure of output.

  See our [guide](https://platform.claude.com/docs/en/agents-and-tools/tool-use/overview?sdk=http) for more details.

  - `Tool object`

    - `type: optional "custom" or null`

    - `input_schema: object`

      [JSON schema](https://json-schema.org/draft/2020-12) for this tool's input.

      This defines the shape of the `input` that your tool accepts and that the model will produce.

      - `type: "object"`

      - `properties: optional map[unknown] or null`

      - `required: optional array of string or null`

    - `name: string`

      Name of the tool.

      This is how the tool will be called by the model and in `tool_use` blocks.

      minLength: 1, maxLength: 128, pattern: ^[a-zA-Z0-9_-]{1,128}$

    - `allowed_callers: optional array of "direct" or "code_execution_20250825" or "code_execution_20260120" or "code_execution_20260521"`

      - `"direct"`

      - `"code_execution_20250825"`

      - `"code_execution_20260120"`

      - `"code_execution_20260521"`

    - `cache_control: optional CacheControlEphemeral or null`

      Create a cache control breakpoint at this content block.

    - `defer_loading: optional boolean`

      If true, tool will not be included in initial system prompt. Only loaded when returned via tool_reference from tool search.

    - `description: optional string`

      Description of what this tool does.

      Tool descriptions should be as detailed as possible. The more information that the model has about what the tool is and how to use it, the better it will perform. You can use natural language descriptions to reinforce important aspects of the tool input JSON schema.

    - `eager_input_streaming: optional boolean or null`

      Enable eager input streaming for this tool. When true, tool input parameters will be streamed incrementally as they are generated, and types will be inferred on-the-fly rather than buffering the full JSON output. When false, streaming is disabled for this tool even if the fine-grained-tool-streaming beta is active. When null (default), uses the default behavior based on beta headers.

    - `input_examples: optional array of map[unknown]`

    - `strict: optional boolean`

      When true, guarantees schema validation on tool names and inputs

  - `ToolBash20250124 object`

    - `type: "bash_20250124"`

    - `name: "bash"`

      Name of the tool.

      This is how the tool will be called by the model and in `tool_use` blocks.

    - `allowed_callers: optional array of "direct" or "code_execution_20250825" or "code_execution_20260120" or "code_execution_20260521"`

      - `"direct"`

      - `"code_execution_20250825"`

      - `"code_execution_20260120"`

      - `"code_execution_20260521"`

    - `cache_control: optional CacheControlEphemeral or null`

      Create a cache control breakpoint at this content block.

    - `defer_loading: optional boolean`

      If true, tool will not be included in initial system prompt. Only loaded when returned via tool_reference from tool search.

    - `input_examples: optional array of map[unknown]`

    - `strict: optional boolean`

      When true, guarantees schema validation on tool names and inputs

  - `CodeExecutionTool20250522 object`

    - `type: "code_execution_20250522"`

    - `name: "code_execution"`

      Name of the tool.

      This is how the tool will be called by the model and in `tool_use` blocks.

    - `allowed_callers: optional array of "direct" or "code_execution_20250825" or "code_execution_20260120" or "code_execution_20260521"`

      - `"direct"`

      - `"code_execution_20250825"`

      - `"code_execution_20260120"`

      - `"code_execution_20260521"`

    - `cache_control: optional CacheControlEphemeral or null`

      Create a cache control breakpoint at this content block.

    - `defer_loading: optional boolean`

      If true, tool will not be included in initial system prompt. Only loaded when returned via tool_reference from tool search.

    - `strict: optional boolean`

      When true, guarantees schema validation on tool names and inputs

  - `CodeExecutionTool20250825 object`

    - `type: "code_execution_20250825"`

    - `name: "code_execution"`

      Name of the tool.

      This is how the tool will be called by the model and in `tool_use` blocks.

    - `allowed_callers: optional array of "direct" or "code_execution_20250825" or "code_execution_20260120" or "code_execution_20260521"`

      - `"direct"`

      - `"code_execution_20250825"`

      - `"code_execution_20260120"`

      - `"code_execution_20260521"`

    - `cache_control: optional CacheControlEphemeral or null`

      Create a cache control breakpoint at this content block.

    - `defer_loading: optional boolean`

      If true, tool will not be included in initial system prompt. Only loaded when returned via tool_reference from tool search.

    - `strict: optional boolean`

      When true, guarantees schema validation on tool names and inputs

  - `CodeExecutionTool20260120 object`

    A `tools` entry for the code execution tool, version `code_execution_20260120`. It adds REPL state persistence to version `code_execution_20250825`.

    REPL state persistence applies with programmatic tool calling. With it, the Python interpreter state, such as variable bindings, persists across requests that reuse the container.

    See the [code execution tool guide](https://platform.claude.com/docs/en/agents-and-tools/tool-use/code-execution-tool?sdk=http#tool-versions) to learn what each tool version adds.

    - `type: "code_execution_20260120"`

    - `name: "code_execution"`

      Name of the tool.

      This is how the tool will be called by the model and in `tool_use` blocks.

    - `allowed_callers: optional array of "direct" or "code_execution_20250825" or "code_execution_20260120" or "code_execution_20260521"`

      - `"direct"`

      - `"code_execution_20250825"`

      - `"code_execution_20260120"`

      - `"code_execution_20260521"`

    - `cache_control: optional CacheControlEphemeral or null`

      Create a cache control breakpoint at this content block.

    - `defer_loading: optional boolean`

      If true, tool will not be included in initial system prompt. Only loaded when returned via tool_reference from tool search.

    - `strict: optional boolean`

      When true, guarantees schema validation on tool names and inputs

  - `CodeExecutionTool20260521 object`

    Code execution tool with REPL state persistence.

    - `type: "code_execution_20260521"`

    - `name: "code_execution"`

      Name of the tool.

      This is how the tool will be called by the model and in `tool_use` blocks.

    - `allowed_callers: optional array of "direct" or "code_execution_20250825" or "code_execution_20260120" or "code_execution_20260521"`

      - `"direct"`

      - `"code_execution_20250825"`

      - `"code_execution_20260120"`

      - `"code_execution_20260521"`

    - `cache_control: optional CacheControlEphemeral or null`

      Create a cache control breakpoint at this content block.

    - `defer_loading: optional boolean`

      If true, tool will not be included in initial system prompt. Only loaded when returned via tool_reference from tool search.

    - `strict: optional boolean`

      When true, guarantees schema validation on tool names and inputs

  - `BrowserToolset20260801 object`

    The browser toolset: a single `tools[]` entry (carrying no
    `name`) that declares the browser tool family. The model is served
    the family's tool with any members disabled via `configs` removed
    from its schema.

    - `type: "browser_toolset_20260801"`

    - `cache_control: optional CacheControlEphemeral or null`

      Create a cache control breakpoint at this content block.

    - `configs: optional BrowserToolsetConfigs or null`

      Sparse per-member overrides, keyed by member name. Absent, null, and {} are equivalent; a member's defaults apply wherever its key is absent.

      - `type: optional BrowserTypeConfig or null`

        `type`'s config overrides.

        - `defer_loading: optional boolean or null`

          Defer loading for this member. Must resolve to the same value on every enabled member of the toolset.

        - `enabled: optional boolean or null`

          Whether this member is offered to the model. Default is per member, per the toolset's documentation. A member whose enabled resolves false is withheld from the served schema.

      - `close_tab: optional BrowserCloseTabConfig or null`

        `close_tab`'s config overrides.

        - `defer_loading: optional boolean or null`

          Defer loading for this member. Must resolve to the same value on every enabled member of the toolset.

        - `enabled: optional boolean or null`

          Whether this member is offered to the model. Default is per member, per the toolset's documentation. A member whose enabled resolves false is withheld from the served schema.

      - `double_click: optional BrowserDoubleClickConfig or null`

        `double_click`'s config overrides.

        - `defer_loading: optional boolean or null`

          Defer loading for this member. Must resolve to the same value on every enabled member of the toolset.

        - `enabled: optional boolean or null`

          Whether this member is offered to the model. Default is per member, per the toolset's documentation. A member whose enabled resolves false is withheld from the served schema.

      - `file_upload: optional BrowserFileUploadConfig or null`

        `file_upload`'s config overrides.

        - `defer_loading: optional boolean or null`

          Defer loading for this member. Must resolve to the same value on every enabled member of the toolset.

        - `enabled: optional boolean or null`

          Whether this member is offered to the model. Default is per member, per the toolset's documentation. A member whose enabled resolves false is withheld from the served schema.

      - `find: optional BrowserFindConfig or null`

        `find`'s config overrides.

        - `defer_loading: optional boolean or null`

          Defer loading for this member. Must resolve to the same value on every enabled member of the toolset.

        - `enabled: optional boolean or null`

          Whether this member is offered to the model. Default is per member, per the toolset's documentation. A member whose enabled resolves false is withheld from the served schema.

      - `form_input: optional BrowserFormInputConfig or null`

        `form_input`'s config overrides.

        - `defer_loading: optional boolean or null`

          Defer loading for this member. Must resolve to the same value on every enabled member of the toolset.

        - `enabled: optional boolean or null`

          Whether this member is offered to the model. Default is per member, per the toolset's documentation. A member whose enabled resolves false is withheld from the served schema.

      - `get_page_text: optional BrowserGetPageTextConfig or null`

        `get_page_text`'s config overrides.

        - `defer_loading: optional boolean or null`

          Defer loading for this member. Must resolve to the same value on every enabled member of the toolset.

        - `enabled: optional boolean or null`

          Whether this member is offered to the model. Default is per member, per the toolset's documentation. A member whose enabled resolves false is withheld from the served schema.

      - `hold_key: optional BrowserHoldKeyConfig or null`

        `hold_key`'s config overrides.

        - `defer_loading: optional boolean or null`

          Defer loading for this member. Must resolve to the same value on every enabled member of the toolset.

        - `enabled: optional boolean or null`

          Whether this member is offered to the model. Default is per member, per the toolset's documentation. A member whose enabled resolves false is withheld from the served schema.

      - `hover: optional BrowserHoverConfig or null`

        `hover`'s config overrides.

        - `defer_loading: optional boolean or null`

          Defer loading for this member. Must resolve to the same value on every enabled member of the toolset.

        - `enabled: optional boolean or null`

          Whether this member is offered to the model. Default is per member, per the toolset's documentation. A member whose enabled resolves false is withheld from the served schema.

      - `javascript_exec: optional BrowserJavaScriptExecConfig or null`

        `javascript_exec`'s config overrides.

        - `defer_loading: optional boolean or null`

          Defer loading for this member. Must resolve to the same value on every enabled member of the toolset.

        - `enabled: optional boolean or null`

          Whether this member is offered to the model. Default is per member, per the toolset's documentation. A member whose enabled resolves false is withheld from the served schema.

      - `key: optional BrowserKeyConfig or null`

        `key`'s config overrides.

        - `defer_loading: optional boolean or null`

          Defer loading for this member. Must resolve to the same value on every enabled member of the toolset.

        - `enabled: optional boolean or null`

          Whether this member is offered to the model. Default is per member, per the toolset's documentation. A member whose enabled resolves false is withheld from the served schema.

      - `left_click: optional BrowserLeftClickConfig or null`

        `left_click`'s config overrides.

        - `defer_loading: optional boolean or null`

          Defer loading for this member. Must resolve to the same value on every enabled member of the toolset.

        - `enabled: optional boolean or null`

          Whether this member is offered to the model. Default is per member, per the toolset's documentation. A member whose enabled resolves false is withheld from the served schema.

      - `left_click_drag: optional BrowserLeftClickDragConfig or null`

        `left_click_drag`'s config overrides.

        - `defer_loading: optional boolean or null`

          Defer loading for this member. Must resolve to the same value on every enabled member of the toolset.

        - `enabled: optional boolean or null`

          Whether this member is offered to the model. Default is per member, per the toolset's documentation. A member whose enabled resolves false is withheld from the served schema.

      - `left_mouse_down: optional BrowserLeftMouseDownConfig or null`

        `left_mouse_down`'s config overrides.

        - `defer_loading: optional boolean or null`

          Defer loading for this member. Must resolve to the same value on every enabled member of the toolset.

        - `enabled: optional boolean or null`

          Whether this member is offered to the model. Default is per member, per the toolset's documentation. A member whose enabled resolves false is withheld from the served schema.

      - `left_mouse_up: optional BrowserLeftMouseUpConfig or null`

        `left_mouse_up`'s config overrides.

        - `defer_loading: optional boolean or null`

          Defer loading for this member. Must resolve to the same value on every enabled member of the toolset.

        - `enabled: optional boolean or null`

          Whether this member is offered to the model. Default is per member, per the toolset's documentation. A member whose enabled resolves false is withheld from the served schema.

      - `list_tabs: optional BrowserListTabsConfig or null`

        `list_tabs`'s config overrides.

        - `defer_loading: optional boolean or null`

          Defer loading for this member. Must resolve to the same value on every enabled member of the toolset.

        - `enabled: optional boolean or null`

          Whether this member is offered to the model. Default is per member, per the toolset's documentation. A member whose enabled resolves false is withheld from the served schema.

      - `middle_click: optional BrowserMiddleClickConfig or null`

        `middle_click`'s config overrides.

        - `defer_loading: optional boolean or null`

          Defer loading for this member. Must resolve to the same value on every enabled member of the toolset.

        - `enabled: optional boolean or null`

          Whether this member is offered to the model. Default is per member, per the toolset's documentation. A member whose enabled resolves false is withheld from the served schema.

      - `mouse_move: optional BrowserMouseMoveConfig or null`

        `mouse_move`'s config overrides.

        - `defer_loading: optional boolean or null`

          Defer loading for this member. Must resolve to the same value on every enabled member of the toolset.

        - `enabled: optional boolean or null`

          Whether this member is offered to the model. Default is per member, per the toolset's documentation. A member whose enabled resolves false is withheld from the served schema.

      - `navigate: optional BrowserNavigateConfig or null`

        `navigate`'s config overrides.

        - `defer_loading: optional boolean or null`

          Defer loading for this member. Must resolve to the same value on every enabled member of the toolset.

        - `enabled: optional boolean or null`

          Whether this member is offered to the model. Default is per member, per the toolset's documentation. A member whose enabled resolves false is withheld from the served schema.

      - `new_tab: optional BrowserNewTabConfig or null`

        `new_tab`'s config overrides.

        - `defer_loading: optional boolean or null`

          Defer loading for this member. Must resolve to the same value on every enabled member of the toolset.

        - `enabled: optional boolean or null`

          Whether this member is offered to the model. Default is per member, per the toolset's documentation. A member whose enabled resolves false is withheld from the served schema.

      - `read_console: optional BrowserReadConsoleConfig or null`

        `read_console`'s config overrides.

        - `defer_loading: optional boolean or null`

          Defer loading for this member. Must resolve to the same value on every enabled member of the toolset.

        - `enabled: optional boolean or null`

          Whether this member is offered to the model. Default is per member, per the toolset's documentation. A member whose enabled resolves false is withheld from the served schema.

      - `read_network: optional BrowserReadNetworkConfig or null`

        `read_network`'s config overrides.

        - `defer_loading: optional boolean or null`

          Defer loading for this member. Must resolve to the same value on every enabled member of the toolset.

        - `enabled: optional boolean or null`

          Whether this member is offered to the model. Default is per member, per the toolset's documentation. A member whose enabled resolves false is withheld from the served schema.

      - `read_page: optional BrowserReadPageConfig or null`

        `read_page`'s config overrides.

        - `defer_loading: optional boolean or null`

          Defer loading for this member. Must resolve to the same value on every enabled member of the toolset.

        - `enabled: optional boolean or null`

          Whether this member is offered to the model. Default is per member, per the toolset's documentation. A member whose enabled resolves false is withheld from the served schema.

      - `right_click: optional BrowserRightClickConfig or null`

        `right_click`'s config overrides.

        - `defer_loading: optional boolean or null`

          Defer loading for this member. Must resolve to the same value on every enabled member of the toolset.

        - `enabled: optional boolean or null`

          Whether this member is offered to the model. Default is per member, per the toolset's documentation. A member whose enabled resolves false is withheld from the served schema.

      - `screenshot: optional BrowserScreenshotConfig or null`

        `screenshot`'s config overrides.

        - `defer_loading: optional boolean or null`

          Defer loading for this member. Must resolve to the same value on every enabled member of the toolset.

        - `enabled: optional boolean or null`

          Whether this member is offered to the model. Default is per member, per the toolset's documentation. A member whose enabled resolves false is withheld from the served schema.

      - `scroll: optional BrowserScrollConfig or null`

        `scroll`'s config overrides.

        - `defer_loading: optional boolean or null`

          Defer loading for this member. Must resolve to the same value on every enabled member of the toolset.

        - `enabled: optional boolean or null`

          Whether this member is offered to the model. Default is per member, per the toolset's documentation. A member whose enabled resolves false is withheld from the served schema.

      - `scroll_to: optional BrowserScrollToConfig or null`

        `scroll_to`'s config overrides.

        - `defer_loading: optional boolean or null`

          Defer loading for this member. Must resolve to the same value on every enabled member of the toolset.

        - `enabled: optional boolean or null`

          Whether this member is offered to the model. Default is per member, per the toolset's documentation. A member whose enabled resolves false is withheld from the served schema.

      - `switch_tab: optional BrowserSwitchTabConfig or null`

        `switch_tab`'s config overrides.

        - `defer_loading: optional boolean or null`

          Defer loading for this member. Must resolve to the same value on every enabled member of the toolset.

        - `enabled: optional boolean or null`

          Whether this member is offered to the model. Default is per member, per the toolset's documentation. A member whose enabled resolves false is withheld from the served schema.

      - `triple_click: optional BrowserTripleClickConfig or null`

        `triple_click`'s config overrides.

        - `defer_loading: optional boolean or null`

          Defer loading for this member. Must resolve to the same value on every enabled member of the toolset.

        - `enabled: optional boolean or null`

          Whether this member is offered to the model. Default is per member, per the toolset's documentation. A member whose enabled resolves false is withheld from the served schema.

      - `wait: optional BrowserWaitConfig or null`

        `wait`'s config overrides.

        - `defer_loading: optional boolean or null`

          Defer loading for this member. Must resolve to the same value on every enabled member of the toolset.

        - `enabled: optional boolean or null`

          Whether this member is offered to the model. Default is per member, per the toolset's documentation. A member whose enabled resolves false is withheld from the served schema.

      - `zoom: optional BrowserZoomConfig or null`

        `zoom`'s config overrides.

        - `defer_loading: optional boolean or null`

          Defer loading for this member. Must resolve to the same value on every enabled member of the toolset.

        - `enabled: optional boolean or null`

          Whether this member is offered to the model. Default is per member, per the toolset's documentation. A member whose enabled resolves false is withheld from the served schema.

  - `MemoryTool20250818 object`

    - `type: "memory_20250818"`

    - `name: "memory"`

      Name of the tool.

      This is how the tool will be called by the model and in `tool_use` blocks.

    - `allowed_callers: optional array of "direct" or "code_execution_20250825" or "code_execution_20260120" or "code_execution_20260521"`

      - `"direct"`

      - `"code_execution_20250825"`

      - `"code_execution_20260120"`

      - `"code_execution_20260521"`

    - `cache_control: optional CacheControlEphemeral or null`

      Create a cache control breakpoint at this content block.

    - `defer_loading: optional boolean`

      If true, tool will not be included in initial system prompt. Only loaded when returned via tool_reference from tool search.

    - `input_examples: optional array of map[unknown]`

    - `strict: optional boolean`

      When true, guarantees schema validation on tool names and inputs

  - `ComputerToolset20260801 object`

    The computer toolset: a single `tools[]` entry (carrying no
    `name`) that declares the computer tool family. The model is
    served the family's tool with any members disabled via `configs`
    removed from its schema. Every member is enabled by default, zoom
    included. The single-tool options `display_number` and
    `enable_zoom` are not fields of a toolset entry — it carries only
    `type`, `configs`, and `cache_control`; zoom is controlled
    via `configs.zoom.enabled`.

    - `type: "computer_toolset_20260801"`

    - `cache_control: optional CacheControlEphemeral or null`

      Create a cache control breakpoint at this content block.

    - `configs: optional ComputerToolsetConfigs or null`

      Sparse per-member overrides, keyed by member name. Absent, null, and {} are equivalent; a member's defaults apply wherever its key is absent.

      - `type: optional ComputerTypeConfig or null`

        `type`'s config overrides.

        - `defer_loading: optional boolean or null`

          Defer loading for this member. Must resolve to the same value on every enabled member of the toolset.

        - `enabled: optional boolean or null`

          Whether this member is offered to the model. Default is per member, per the toolset's documentation. A member whose enabled resolves false is withheld from the served schema.

      - `cursor_position: optional ComputerCursorPositionConfig or null`

        `cursor_position`'s config overrides.

        - `defer_loading: optional boolean or null`

          Defer loading for this member. Must resolve to the same value on every enabled member of the toolset.

        - `enabled: optional boolean or null`

          Whether this member is offered to the model. Default is per member, per the toolset's documentation. A member whose enabled resolves false is withheld from the served schema.

      - `double_click: optional ComputerDoubleClickConfig or null`

        `double_click`'s config overrides.

        - `defer_loading: optional boolean or null`

          Defer loading for this member. Must resolve to the same value on every enabled member of the toolset.

        - `enabled: optional boolean or null`

          Whether this member is offered to the model. Default is per member, per the toolset's documentation. A member whose enabled resolves false is withheld from the served schema.

      - `hold_key: optional ComputerHoldKeyConfig or null`

        `hold_key`'s config overrides.

        - `defer_loading: optional boolean or null`

          Defer loading for this member. Must resolve to the same value on every enabled member of the toolset.

        - `enabled: optional boolean or null`

          Whether this member is offered to the model. Default is per member, per the toolset's documentation. A member whose enabled resolves false is withheld from the served schema.

      - `key: optional ComputerKeyConfig or null`

        `key`'s config overrides.

        - `defer_loading: optional boolean or null`

          Defer loading for this member. Must resolve to the same value on every enabled member of the toolset.

        - `enabled: optional boolean or null`

          Whether this member is offered to the model. Default is per member, per the toolset's documentation. A member whose enabled resolves false is withheld from the served schema.

      - `left_click: optional ComputerLeftClickConfig or null`

        `left_click`'s config overrides.

        - `defer_loading: optional boolean or null`

          Defer loading for this member. Must resolve to the same value on every enabled member of the toolset.

        - `enabled: optional boolean or null`

          Whether this member is offered to the model. Default is per member, per the toolset's documentation. A member whose enabled resolves false is withheld from the served schema.

      - `left_click_drag: optional ComputerLeftClickDragConfig or null`

        `left_click_drag`'s config overrides.

        - `defer_loading: optional boolean or null`

          Defer loading for this member. Must resolve to the same value on every enabled member of the toolset.

        - `enabled: optional boolean or null`

          Whether this member is offered to the model. Default is per member, per the toolset's documentation. A member whose enabled resolves false is withheld from the served schema.

      - `left_mouse_down: optional ComputerLeftMouseDownConfig or null`

        `left_mouse_down`'s config overrides.

        - `defer_loading: optional boolean or null`

          Defer loading for this member. Must resolve to the same value on every enabled member of the toolset.

        - `enabled: optional boolean or null`

          Whether this member is offered to the model. Default is per member, per the toolset's documentation. A member whose enabled resolves false is withheld from the served schema.

      - `left_mouse_up: optional ComputerLeftMouseUpConfig or null`

        `left_mouse_up`'s config overrides.

        - `defer_loading: optional boolean or null`

          Defer loading for this member. Must resolve to the same value on every enabled member of the toolset.

        - `enabled: optional boolean or null`

          Whether this member is offered to the model. Default is per member, per the toolset's documentation. A member whose enabled resolves false is withheld from the served schema.

      - `middle_click: optional ComputerMiddleClickConfig or null`

        `middle_click`'s config overrides.

        - `defer_loading: optional boolean or null`

          Defer loading for this member. Must resolve to the same value on every enabled member of the toolset.

        - `enabled: optional boolean or null`

          Whether this member is offered to the model. Default is per member, per the toolset's documentation. A member whose enabled resolves false is withheld from the served schema.

      - `mouse_move: optional ComputerMouseMoveConfig or null`

        `mouse_move`'s config overrides.

        - `defer_loading: optional boolean or null`

          Defer loading for this member. Must resolve to the same value on every enabled member of the toolset.

        - `enabled: optional boolean or null`

          Whether this member is offered to the model. Default is per member, per the toolset's documentation. A member whose enabled resolves false is withheld from the served schema.

      - `right_click: optional ComputerRightClickConfig or null`

        `right_click`'s config overrides.

        - `defer_loading: optional boolean or null`

          Defer loading for this member. Must resolve to the same value on every enabled member of the toolset.

        - `enabled: optional boolean or null`

          Whether this member is offered to the model. Default is per member, per the toolset's documentation. A member whose enabled resolves false is withheld from the served schema.

      - `screenshot: optional ComputerScreenshotConfig or null`

        `screenshot`'s config overrides.

        - `defer_loading: optional boolean or null`

          Defer loading for this member. Must resolve to the same value on every enabled member of the toolset.

        - `enabled: optional boolean or null`

          Whether this member is offered to the model. Default is per member, per the toolset's documentation. A member whose enabled resolves false is withheld from the served schema.

      - `scroll: optional ComputerScrollConfig or null`

        `scroll`'s config overrides.

        - `defer_loading: optional boolean or null`

          Defer loading for this member. Must resolve to the same value on every enabled member of the toolset.

        - `enabled: optional boolean or null`

          Whether this member is offered to the model. Default is per member, per the toolset's documentation. A member whose enabled resolves false is withheld from the served schema.

      - `triple_click: optional ComputerTripleClickConfig or null`

        `triple_click`'s config overrides.

        - `defer_loading: optional boolean or null`

          Defer loading for this member. Must resolve to the same value on every enabled member of the toolset.

        - `enabled: optional boolean or null`

          Whether this member is offered to the model. Default is per member, per the toolset's documentation. A member whose enabled resolves false is withheld from the served schema.

      - `wait: optional ComputerWaitConfig or null`

        `wait`'s config overrides.

        - `defer_loading: optional boolean or null`

          Defer loading for this member. Must resolve to the same value on every enabled member of the toolset.

        - `enabled: optional boolean or null`

          Whether this member is offered to the model. Default is per member, per the toolset's documentation. A member whose enabled resolves false is withheld from the served schema.

      - `zoom: optional ComputerZoomConfig or null`

        `zoom`'s config overrides.

        - `defer_loading: optional boolean or null`

          Defer loading for this member. Must resolve to the same value on every enabled member of the toolset.

        - `enabled: optional boolean or null`

          Whether this member is offered to the model. Default is per member, per the toolset's documentation. A member whose enabled resolves false is withheld from the served schema.

  - `ToolTextEditor20250124 object`

    - `type: "text_editor_20250124"`

    - `name: "str_replace_editor"`

      Name of the tool.

      This is how the tool will be called by the model and in `tool_use` blocks.

    - `allowed_callers: optional array of "direct" or "code_execution_20250825" or "code_execution_20260120" or "code_execution_20260521"`

      - `"direct"`

      - `"code_execution_20250825"`

      - `"code_execution_20260120"`

      - `"code_execution_20260521"`

    - `cache_control: optional CacheControlEphemeral or null`

      Create a cache control breakpoint at this content block.

    - `defer_loading: optional boolean`

      If true, tool will not be included in initial system prompt. Only loaded when returned via tool_reference from tool search.

    - `input_examples: optional array of map[unknown]`

    - `strict: optional boolean`

      When true, guarantees schema validation on tool names and inputs

  - `ToolTextEditor20250429 object`

    - `type: "text_editor_20250429"`

    - `name: "str_replace_based_edit_tool"`

      Name of the tool.

      This is how the tool will be called by the model and in `tool_use` blocks.

    - `allowed_callers: optional array of "direct" or "code_execution_20250825" or "code_execution_20260120" or "code_execution_20260521"`

      - `"direct"`

      - `"code_execution_20250825"`

      - `"code_execution_20260120"`

      - `"code_execution_20260521"`

    - `cache_control: optional CacheControlEphemeral or null`

      Create a cache control breakpoint at this content block.

    - `defer_loading: optional boolean`

      If true, tool will not be included in initial system prompt. Only loaded when returned via tool_reference from tool search.

    - `input_examples: optional array of map[unknown]`

    - `strict: optional boolean`

      When true, guarantees schema validation on tool names and inputs

  - `ToolTextEditor20250728 object`

    - `type: "text_editor_20250728"`

    - `name: "str_replace_based_edit_tool"`

      Name of the tool.

      This is how the tool will be called by the model and in `tool_use` blocks.

    - `allowed_callers: optional array of "direct" or "code_execution_20250825" or "code_execution_20260120" or "code_execution_20260521"`

      - `"direct"`

      - `"code_execution_20250825"`

      - `"code_execution_20260120"`

      - `"code_execution_20260521"`

    - `cache_control: optional CacheControlEphemeral or null`

      Create a cache control breakpoint at this content block.

    - `defer_loading: optional boolean`

      If true, tool will not be included in initial system prompt. Only loaded when returned via tool_reference from tool search.

    - `input_examples: optional array of map[unknown]`

    - `max_characters: optional number or null`

      Maximum number of characters to display when viewing a file. If not specified, defaults to displaying the full file.

      minimum: 1

    - `strict: optional boolean`

      When true, guarantees schema validation on tool names and inputs

  - `WebSearchTool20250305 object`

    - `type: "web_search_20250305"`

    - `name: "web_search"`

      Name of the tool.

      This is how the tool will be called by the model and in `tool_use` blocks.

    - `allowed_callers: optional array of "direct" or "code_execution_20250825" or "code_execution_20260120" or "code_execution_20260521"`

      - `"direct"`

      - `"code_execution_20250825"`

      - `"code_execution_20260120"`

      - `"code_execution_20260521"`

    - `allowed_domains: optional array of string or null`

      If provided, only these domains will be included in results. Cannot be used alongside `blocked_domains`.

    - `blocked_domains: optional array of string or null`

      If provided, these domains will never appear in results. Cannot be used alongside `allowed_domains`.

    - `cache_control: optional CacheControlEphemeral or null`

      Create a cache control breakpoint at this content block.

    - `defer_loading: optional boolean`

      If true, tool will not be included in initial system prompt. Only loaded when returned via tool_reference from tool search.

    - `max_uses: optional number or null`

      Maximum number of times the tool can be used in the API request.

      minimum: 1

    - `strict: optional boolean`

      When true, guarantees schema validation on tool names and inputs

    - `user_location: optional UserLocation or null`

      Parameters for the user's location. Used to provide more relevant search results.

      - `type: "approximate"`

      - `city: optional string or null`

        The city of the user.

        minLength: 1, maxLength: 255

      - `country: optional string or null`

        The two letter [ISO country code](https://en.wikipedia.org/wiki/ISO_3166-1_alpha-2) of the user.

        minLength: 2, maxLength: 2

      - `region: optional string or null`

        The region of the user.

        minLength: 1, maxLength: 255

      - `timezone: optional string or null`

        The [IANA timezone](https://nodatime.org/TimeZones) of the user.

        minLength: 1, maxLength: 255

  - `WebFetchTool20250910 object`

    - `type: "web_fetch_20250910"`

    - `name: "web_fetch"`

      Name of the tool.

      This is how the tool will be called by the model and in `tool_use` blocks.

    - `allowed_callers: optional array of "direct" or "code_execution_20250825" or "code_execution_20260120" or "code_execution_20260521"`

      - `"direct"`

      - `"code_execution_20250825"`

      - `"code_execution_20260120"`

      - `"code_execution_20260521"`

    - `allowed_domains: optional array of string or null`

      List of domains to allow fetching from

    - `blocked_domains: optional array of string or null`

      List of domains to block fetching from

    - `cache_control: optional CacheControlEphemeral or null`

      Create a cache control breakpoint at this content block.

    - `citations: optional CitationsConfigParam or null`

      Citations configuration for fetched documents. Citations are disabled by default.

    - `defer_loading: optional boolean`

      If true, tool will not be included in initial system prompt. Only loaded when returned via tool_reference from tool search.

    - `max_content_tokens: optional number or null`

      Maximum number of tokens used by including web page text content in the context. The limit is approximate and does not apply to binary content such as PDFs.

      minimum: 1

    - `max_uses: optional number or null`

      Maximum number of times the tool can be used in the API request.

      minimum: 1

    - `strict: optional boolean`

      When true, guarantees schema validation on tool names and inputs

    - `url_sources: optional WebFetchURLSources or null`

      Which sources contribute to the set of URLs the tool may fetch. Omitted means every source.

      - `client_tool_results: optional WebFetchURLSourceAll or WebFetchURLSourceNone or WebFetchURLSourceOnly or WebFetchURLSourceExcept`

        Which client tools' results contribute fetchable URLs: "all", "none", or an only or except list of client tool names from tools[].

        - `WebFetchURLSourceAll object`

          The `url_sources` variant under which a source contributes in
          full: every result of the tool filter's source, or all user input.

          - `type: "all"`

        - `WebFetchURLSourceNone object`

          The `url_sources` variant under which a source contributes nothing:
          no result of the tool filter's source, or no user input.

          - `type: "none"`

        - `WebFetchURLSourceOnly object`

          The tool filter variant under which only the named tools' results
          contribute.

          - `type: "only"`

          - `tools: array of WebFetchURLSourceToolReference`

            - `type: "tool_reference"`

            - `name: string`

        - `WebFetchURLSourceExcept object`

          The tool filter variant under which every result but the named
          tools' contributes.

          - `type: "except"`

          - `tools: array of WebFetchURLSourceToolReference`

            - `type: "tool_reference"`

            - `name: string`

      - `server_tool_results: optional WebFetchURLSourceAll or WebFetchURLSourceNone or WebFetchURLSourceOnly or WebFetchURLSourceExcept`

        Which server tools' results contribute fetchable URLs: "all", "none", or an only or except list of server tool names from tools[]; only web_search and web_fetch results ever contribute.

        - `WebFetchURLSourceAll object`

          The `url_sources` variant under which a source contributes in
          full: every result of the tool filter's source, or all user input.

        - `WebFetchURLSourceNone object`

          The `url_sources` variant under which a source contributes nothing:
          no result of the tool filter's source, or no user input.

        - `WebFetchURLSourceOnly object`

          The tool filter variant under which only the named tools' results
          contribute.

        - `WebFetchURLSourceExcept object`

          The tool filter variant under which every result but the named
          tools' contributes.

      - `user_input: optional WebFetchURLSourceAll or WebFetchURLSourceNone`

        Whether URLs in user messages are fetchable: "all" or "none".

        - `WebFetchURLSourceAll object`

          The `url_sources` variant under which a source contributes in
          full: every result of the tool filter's source, or all user input.

        - `WebFetchURLSourceNone object`

          The `url_sources` variant under which a source contributes nothing:
          no result of the tool filter's source, or no user input.

  - `WebSearchTool20260209 object`

    - `type: "web_search_20260209"`

    - `name: "web_search"`

      Name of the tool.

      This is how the tool will be called by the model and in `tool_use` blocks.

    - `allowed_callers: optional array of "direct" or "code_execution_20250825" or "code_execution_20260120" or "code_execution_20260521"`

      - `"direct"`

      - `"code_execution_20250825"`

      - `"code_execution_20260120"`

      - `"code_execution_20260521"`

    - `allowed_domains: optional array of string or null`

      If provided, only these domains will be included in results. Cannot be used alongside `blocked_domains`.

    - `blocked_domains: optional array of string or null`

      If provided, these domains will never appear in results. Cannot be used alongside `allowed_domains`.

    - `cache_control: optional CacheControlEphemeral or null`

      Create a cache control breakpoint at this content block.

    - `defer_loading: optional boolean`

      If true, tool will not be included in initial system prompt. Only loaded when returned via tool_reference from tool search.

    - `max_uses: optional number or null`

      Maximum number of times the tool can be used in the API request.

      minimum: 1

    - `strict: optional boolean`

      When true, guarantees schema validation on tool names and inputs

    - `user_location: optional UserLocation or null`

      Parameters for the user's location. Used to provide more relevant search results.

  - `WebFetchTool20260209 object`

    - `type: "web_fetch_20260209"`

    - `name: "web_fetch"`

      Name of the tool.

      This is how the tool will be called by the model and in `tool_use` blocks.

    - `allowed_callers: optional array of "direct" or "code_execution_20250825" or "code_execution_20260120" or "code_execution_20260521"`

      - `"direct"`

      - `"code_execution_20250825"`

      - `"code_execution_20260120"`

      - `"code_execution_20260521"`

    - `allowed_domains: optional array of string or null`

      List of domains to allow fetching from

    - `blocked_domains: optional array of string or null`

      List of domains to block fetching from

    - `cache_control: optional CacheControlEphemeral or null`

      Create a cache control breakpoint at this content block.

    - `citations: optional CitationsConfigParam or null`

      Citations configuration for fetched documents. Citations are disabled by default.

    - `defer_loading: optional boolean`

      If true, tool will not be included in initial system prompt. Only loaded when returned via tool_reference from tool search.

    - `max_content_tokens: optional number or null`

      Maximum number of tokens used by including web page text content in the context. The limit is approximate and does not apply to binary content such as PDFs.

      minimum: 1

    - `max_uses: optional number or null`

      Maximum number of times the tool can be used in the API request.

      minimum: 1

    - `strict: optional boolean`

      When true, guarantees schema validation on tool names and inputs

    - `url_sources: optional WebFetchURLSources or null`

      Which sources contribute to the set of URLs the tool may fetch. Omitted means every source.

  - `WebFetchTool20260309 object`

    Web fetch tool with use_cache parameter for bypassing cached content.

    - `type: "web_fetch_20260309"`

    - `name: "web_fetch"`

      Name of the tool.

      This is how the tool will be called by the model and in `tool_use` blocks.

    - `allowed_callers: optional array of "direct" or "code_execution_20250825" or "code_execution_20260120" or "code_execution_20260521"`

      - `"direct"`

      - `"code_execution_20250825"`

      - `"code_execution_20260120"`

      - `"code_execution_20260521"`

    - `allowed_domains: optional array of string or null`

      List of domains to allow fetching from

    - `blocked_domains: optional array of string or null`

      List of domains to block fetching from

    - `cache_control: optional CacheControlEphemeral or null`

      Create a cache control breakpoint at this content block.

    - `citations: optional CitationsConfigParam or null`

      Citations configuration for fetched documents. Citations are disabled by default.

    - `defer_loading: optional boolean`

      If true, tool will not be included in initial system prompt. Only loaded when returned via tool_reference from tool search.

    - `max_content_tokens: optional number or null`

      Maximum number of tokens used by including web page text content in the context. The limit is approximate and does not apply to binary content such as PDFs.

      minimum: 1

    - `max_uses: optional number or null`

      Maximum number of times the tool can be used in the API request.

      minimum: 1

    - `strict: optional boolean`

      When true, guarantees schema validation on tool names and inputs

    - `url_sources: optional WebFetchURLSources or null`

      Which sources contribute to the set of URLs the tool may fetch. Omitted means every source.

    - `use_cache: optional boolean`

      Whether to use cached content. Set to false to bypass the cache and fetch fresh content. Only set to false when the user explicitly requests fresh content or when fetching rapidly-changing sources.

  - `WebSearchTool20260318 object`

    - `type: "web_search_20260318"`

    - `name: "web_search"`

      Name of the tool.

      This is how the tool will be called by the model and in `tool_use` blocks.

    - `allowed_callers: optional array of "direct" or "code_execution_20250825" or "code_execution_20260120" or "code_execution_20260521"`

      - `"direct"`

      - `"code_execution_20250825"`

      - `"code_execution_20260120"`

      - `"code_execution_20260521"`

    - `allowed_domains: optional array of string or null`

      If provided, only these domains will be included in results. Cannot be used alongside `blocked_domains`.

    - `blocked_domains: optional array of string or null`

      If provided, these domains will never appear in results. Cannot be used alongside `allowed_domains`.

    - `cache_control: optional CacheControlEphemeral or null`

      Create a cache control breakpoint at this content block.

    - `defer_loading: optional boolean`

      If true, tool will not be included in initial system prompt. Only loaded when returned via tool_reference from tool search.

    - `max_uses: optional number or null`

      Maximum number of times the tool can be used in the API request.

      minimum: 1

    - `response_inclusion: optional "full" or "excluded"`

      How this tool's result blocks appear in the API response when the result was consumed by a completed code_execution call in the same turn. 'full' returns the complete content (default). 'excluded' drops the nested server_tool_use and result block pair entirely. Results from direct calls, or from code_execution calls that paused before completing, are always returned in full so they can be sent back on the next turn.

      - `"full"`

      - `"excluded"`

    - `strict: optional boolean`

      When true, guarantees schema validation on tool names and inputs

    - `user_location: optional UserLocation or null`

      Parameters for the user's location. Used to provide more relevant search results.

  - `WebFetchTool20260318 object`

    - `type: "web_fetch_20260318"`

    - `name: "web_fetch"`

      Name of the tool.

      This is how the tool will be called by the model and in `tool_use` blocks.

    - `allowed_callers: optional array of "direct" or "code_execution_20250825" or "code_execution_20260120" or "code_execution_20260521"`

      - `"direct"`

      - `"code_execution_20250825"`

      - `"code_execution_20260120"`

      - `"code_execution_20260521"`

    - `allowed_domains: optional array of string or null`

      List of domains to allow fetching from

    - `blocked_domains: optional array of string or null`

      List of domains to block fetching from

    - `cache_control: optional CacheControlEphemeral or null`

      Create a cache control breakpoint at this content block.

    - `citations: optional CitationsConfigParam or null`

      Citations configuration for fetched documents. Citations are disabled by default.

    - `defer_loading: optional boolean`

      If true, tool will not be included in initial system prompt. Only loaded when returned via tool_reference from tool search.

    - `max_content_tokens: optional number or null`

      Maximum number of tokens used by including web page text content in the context. The limit is approximate and does not apply to binary content such as PDFs.

      minimum: 1

    - `max_uses: optional number or null`

      Maximum number of times the tool can be used in the API request.

      minimum: 1

    - `response_inclusion: optional "full" or "excluded"`

      How this tool's result blocks appear in the API response when the result was consumed by a completed code_execution call in the same turn. 'full' returns the complete content (default). 'excluded' drops the nested server_tool_use and result block pair entirely. Results from direct calls, or from code_execution calls that paused before completing, are always returned in full so they can be sent back on the next turn.

      - `"full"`

      - `"excluded"`

    - `strict: optional boolean`

      When true, guarantees schema validation on tool names and inputs

    - `url_sources: optional WebFetchURLSources or null`

      Which sources contribute to the set of URLs the tool may fetch. Omitted means every source.

    - `use_cache: optional boolean`

      Whether to use cached content. Set to false to bypass the cache and fetch fresh content. Only set to false when the user explicitly requests fresh content or when fetching rapidly-changing sources.

  - `ToolSearchToolBM25_20251119 object`

    - `type: "tool_search_tool_bm25_20251119" or "tool_search_tool_bm25"`

      - `"tool_search_tool_bm25_20251119"`

      - `"tool_search_tool_bm25"`

    - `name: "tool_search_tool_bm25"`

      Name of the tool.

      This is how the tool will be called by the model and in `tool_use` blocks.

    - `allowed_callers: optional array of "direct" or "code_execution_20250825" or "code_execution_20260120" or "code_execution_20260521"`

      - `"direct"`

      - `"code_execution_20250825"`

      - `"code_execution_20260120"`

      - `"code_execution_20260521"`

    - `cache_control: optional CacheControlEphemeral or null`

      Create a cache control breakpoint at this content block.

    - `defer_loading: optional boolean`

      If true, tool will not be included in initial system prompt. Only loaded when returned via tool_reference from tool search.

    - `strict: optional boolean`

      When true, guarantees schema validation on tool names and inputs

  - `ToolSearchToolRegex20251119 object`

    - `type: "tool_search_tool_regex_20251119" or "tool_search_tool_regex"`

      - `"tool_search_tool_regex_20251119"`

      - `"tool_search_tool_regex"`

    - `name: "tool_search_tool_regex"`

      Name of the tool.

      This is how the tool will be called by the model and in `tool_use` blocks.

    - `allowed_callers: optional array of "direct" or "code_execution_20250825" or "code_execution_20260120" or "code_execution_20260521"`

      - `"direct"`

      - `"code_execution_20250825"`

      - `"code_execution_20260120"`

      - `"code_execution_20260521"`

    - `cache_control: optional CacheControlEphemeral or null`

      Create a cache control breakpoint at this content block.

    - `defer_loading: optional boolean`

      If true, tool will not be included in initial system prompt. Only loaded when returned via tool_reference from tool search.

    - `strict: optional boolean`

      When true, guarantees schema validation on tool names and inputs

  - `WaitTool20261101 object`

    The tool that the model calls when it has nothing to do until a running
    tool call has a result.

    Declare it from the first request of a conversation, so that `tools` does not
    change midway. A request must declare it once `messages` holds a `tool_result`
    whose `status` is `running`, or a later result for the same call.

    The API does not wait. After a `wait` call, send your next request when a
    result is ready, or when any `timeout_seconds` in the `wait` call's input or
    your `max_wait_seconds` has passed. In that request, answer the `wait` call
    with a `tool_result` of its own, and send each ready result as a `tool_result`
    with the `tool_use_id` of the call that it belongs to.

    - `type: "wait_20261101"`

    - `name: "wait"`

      Name of the tool.

      This is how the tool will be called by the model and in `tool_use` blocks.

    - `cache_control: optional CacheControlEphemeral or null`

      Create a cache control breakpoint at this content block.

    - `max_wait_seconds: optional number`

      The longest that one wait may last, in seconds. The model is told this limit. The API does not enforce it, so your code must end the wait.

      minimum: 1, maximum: 86400

## Returns

- `Message object`

  - `type: "message"`

    Object type.

    For Messages, this is always `"message"`.

    default: message

  - `id: string`

    Unique object identifier.

    The format and length of IDs may change over time.

  - `container: Container or null`

    Information about the container used in this request.

    This will be non-null if a container tool (e.g. code execution) was used.

    - `id: string`

      Identifier for the container used in this request

    - `expires_at: string`

      The time at which the container will expire.

      format: date-time

    - `skills: array of ContainerSkill or null`

      Skills loaded in the container

      - `type: "anthropic" or "custom"`

        Type of skill - either 'anthropic' (built-in) or 'custom' (user-defined)

        - `"anthropic"`

        - `"custom"`

      - `skill_id: string`

        Skill ID

        minLength: 1, maxLength: 64

      - `version: string`

        The resolved version: a skill version ID for custom skills.

        minLength: 1, maxLength: 64

  - `content: array of ContentBlock`

    Content generated by the model.

    This is an array of content blocks, each of which has a `type` that determines its shape.

    Example:

    ```json
    [{"type": "text", "text": "Hi, I'm Claude."}]
    ```

    If the request input `messages` ended with an `assistant` turn, then the response `content` will continue directly from that last turn. You can use this to constrain the model's output.

    For example, if the input `messages` were:

    ```json
    [
      {"role": "user", "content": "What's the Greek name for Sun? (A) Sol (B) Helios (C) Sun"},
      {"role": "assistant", "content": "The best answer is ("}
    ]
    ```

    Then the response `content` might be:

    ```json
    [{"type": "text", "text": "B)"}]
    ```

    - `TextBlock object`

      - `type: "text"`

        default: text

      - `citations: array of TextCitation or null`

        Citations supporting the text block.

        The type of citation returned will depend on the type of document being cited. Citing a PDF results in `page_location`, plain text results in `char_location`, and content document results in `content_block_location`.

        - `CitationCharLocation object`

          - `type: "char_location"`

            default: char_location

          - `cited_text: string`

          - `document_index: number`

            minimum: 0

          - `document_title: string or null`

          - `end_char_index: number`

          - `file_id: string or null`

          - `start_char_index: number`

            minimum: 0

        - `CitationPageLocation object`

          - `type: "page_location"`

            default: page_location

          - `cited_text: string`

          - `document_index: number`

            minimum: 0

          - `document_title: string or null`

          - `end_page_number: number`

          - `file_id: string or null`

          - `start_page_number: number`

            minimum: 1

        - `CitationContentBlockLocation object`

          - `type: "content_block_location"`

            default: content_block_location

          - `cited_text: string`

            The full text of the cited block range, concatenated.

            Always equals the contents of `content[start_block_index:end_block_index]` joined together. The text block is the minimal citable unit; this field is never a substring of a single block. Not counted toward output tokens, and not counted toward input tokens when sent back in subsequent turns.

          - `document_index: number`

            minimum: 0

          - `document_title: string or null`

          - `end_block_index: number`

            Exclusive 0-based end index of the cited block range in the source's `content` array.

            Always greater than `start_block_index`; a single-block citation has `end_block_index = start_block_index + 1`.

          - `file_id: string or null`

          - `start_block_index: number`

            0-based index of the first cited block in the source's `content` array.

            minimum: 0

        - `CitationsWebSearchResultLocation object`

          - `type: "web_search_result_location"`

            default: web_search_result_location

          - `cited_text: string`

          - `encrypted_index: string`

          - `title: string or null`

            maxLength: 512

          - `url: string`

        - `CitationsSearchResultLocation object`

          - `type: "search_result_location"`

            default: search_result_location

          - `cited_text: string`

            The full text of the cited block range, concatenated.

            Always equals the contents of `content[start_block_index:end_block_index]` joined together. The text block is the minimal citable unit; this field is never a substring of a single block. Not counted toward output tokens, and not counted toward input tokens when sent back in subsequent turns.

          - `end_block_index: number`

            Exclusive 0-based end index of the cited block range in the source's `content` array.

            Always greater than `start_block_index`; a single-block citation has `end_block_index = start_block_index + 1`.

          - `search_result_index: number`

            0-based index of the cited search result among all `search_result` content blocks in the request, in the order they appear across messages and tool results.

            Counted separately from `document_index`; server-side web search results are not included in this count.

            minimum: 0

          - `source: string`

          - `start_block_index: number`

            0-based index of the first cited block in the source's `content` array.

            minimum: 0

          - `title: string or null`

      - `text: string`

    - `ThinkingBlock object`

      - `type: "thinking"`

        default: thinking

      - `signature: string`

        A value used to verify that this thinking block was generated by Claude when it is passed back to the API.

        This is an opaque field and should not be interpreted or parsed. When passing thinking blocks back to the API (required when using tools with extended thinking), pass them back exactly as received, with this field intact.

        See [extended thinking](https://platform.claude.com/docs/en/build-with-claude/extended-thinking?sdk=http) for details.

      - `thinking: string`

        The text of Claude's thinking process for this block.

    - `RedactedThinkingBlock object`

      - `type: "redacted_thinking"`

        default: redacted_thinking

      - `data: string`

        The contents of this redacted thinking block, returned when portions of the model's thinking were safety-redacted. This field is opaque and encrypted, with no readable content.

        Pass `redacted_thinking` blocks back to the API unchanged when continuing a multi-turn conversation.

        See [extended thinking](https://platform.claude.com/docs/en/build-with-claude/extended-thinking?sdk=http#redacted-thinking-blocks) for details.

    - `ToolUseBlock object`

      - `type: "tool_use"`

        default: tool_use

      - `id: string`

        pattern: ^[a-zA-Z0-9_-]+$

      - `caller: DirectCaller or ServerToolCaller or ServerToolCaller20260120`

        default: {"type":"direct"}

        - `DirectCaller object`

          Tool invocation directly from the model.

          - `type: "direct"`

        - `ServerToolCaller object`

          Tool invocation generated by a server-side tool.

          - `type: "code_execution_20250825"`

          - `tool_id: string`

            pattern: ^srvtoolu_[a-zA-Z0-9_]+$

        - `ServerToolCaller20260120 object`

          - `type: "code_execution_20260120"`

          - `tool_id: string`

            pattern: ^srvtoolu_[a-zA-Z0-9_]+$

      - `input: map[unknown]`

      - `name: string`

        minLength: 1

      - `toolset_name: optional string or null`

        For a toolset member tool_use, the toolset family.

        minLength: 1, maxLength: 64, pattern: ^[a-zA-Z0-9_-]+$

    - `ServerToolUseBlock object`

      - `type: "server_tool_use"`

        default: server_tool_use

      - `id: string`

        pattern: ^srvtoolu_[a-zA-Z0-9_]+$

      - `caller: DirectCaller or ServerToolCaller or ServerToolCaller20260120`

        default: {"type":"direct"}

        - `DirectCaller object`

          Tool invocation directly from the model.

        - `ServerToolCaller object`

          Tool invocation generated by a server-side tool.

        - `ServerToolCaller20260120 object`

      - `input: map[unknown]`

      - `name: "web_search" or "web_fetch" or "code_execution" or 4 more`

        - `"web_search"`

        - `"web_fetch"`

        - `"code_execution"`

        - `"bash_code_execution"`

        - `"text_editor_code_execution"`

        - `"tool_search_tool_regex"`

        - `"tool_search_tool_bm25"`

    - `WebSearchToolResultBlock object`

      - `type: "web_search_tool_result"`

        default: web_search_tool_result

      - `caller: DirectCaller or ServerToolCaller or ServerToolCaller20260120`

        default: {"type":"direct"}

        - `DirectCaller object`

          Tool invocation directly from the model.

        - `ServerToolCaller object`

          Tool invocation generated by a server-side tool.

        - `ServerToolCaller20260120 object`

      - `content: WebSearchToolResultBlockContent`

        - `WebSearchToolResultErrorObject object`

          - `type: "web_search_tool_result_error"`

            default: web_search_tool_result_error

          - `error_code: WebSearchToolResultErrorCode`

            - `"invalid_tool_input"`

            - `"unavailable"`

            - `"max_uses_exceeded"`

            - `"too_many_requests"`

            - `"query_too_long"`

            - `"request_too_large"`

        - `array of WebSearchResultBlock`

          - `type: "web_search_result"`

            default: web_search_result

          - `encrypted_content: string`

          - `page_age: string or null`

          - `title: string`

          - `url: string`

      - `tool_use_id: string`

        pattern: ^srvtoolu_[a-zA-Z0-9_]+$

    - `WebFetchToolResultBlock object`

      - `type: "web_fetch_tool_result"`

        default: web_fetch_tool_result

      - `caller: DirectCaller or ServerToolCaller or ServerToolCaller20260120`

        default: {"type":"direct"}

        - `DirectCaller object`

          Tool invocation directly from the model.

        - `ServerToolCaller object`

          Tool invocation generated by a server-side tool.

        - `ServerToolCaller20260120 object`

      - `content: WebFetchToolResultErrorBlock or WebFetchBlock`

        - `WebFetchToolResultErrorBlock object`

          - `type: "web_fetch_tool_result_error"`

            default: web_fetch_tool_result_error

          - `error_code: WebFetchToolResultErrorCode`

            - `"invalid_tool_input"`

            - `"url_too_long"`

            - `"url_not_allowed"`

            - `"url_not_in_prior_context"`

            - `"url_not_accessible"`

            - `"unsupported_content_type"`

            - `"too_many_requests"`

            - `"max_uses_exceeded"`

            - `"unavailable"`

            - `"content_too_large"`

        - `WebFetchBlock object`

          - `type: "web_fetch_result"`

            default: web_fetch_result

          - `content: DocumentBlock`

            - `type: "document"`

              default: document

            - `citations: CitationsConfig or null`

              Citation configuration for the document

              - `enabled: boolean`

                default: false

            - `source: Base64PDFSource or PlainTextSource`

              - `Base64PDFSource object`

                - `type: "base64"`

                - `data: string`

                  format: byte

                - `media_type: "application/pdf"`

              - `PlainTextSource object`

                - `type: "text"`

                - `data: string`

                - `media_type: "text/plain"`

            - `title: string or null`

              The title of the document

          - `retrieved_at: string or null`

            ISO 8601 timestamp when the content was retrieved

          - `url: string`

            Fetched content URL

      - `tool_use_id: string`

        pattern: ^srvtoolu_[a-zA-Z0-9_]+$

    - `CodeExecutionToolResultBlock object`

      - `type: "code_execution_tool_result"`

        default: code_execution_tool_result

      - `content: CodeExecutionToolResultBlockContent`

        - `CodeExecutionToolResultErrorObject object`

          - `type: "code_execution_tool_result_error"`

            default: code_execution_tool_result_error

          - `error_code: CodeExecutionToolResultErrorCode`

            - `"invalid_tool_input"`

            - `"unavailable"`

            - `"too_many_requests"`

            - `"execution_time_exceeded"`

        - `CodeExecutionResultBlock object`

          - `type: "code_execution_result"`

            default: code_execution_result

          - `content: array of CodeExecutionOutputBlock`

            - `type: "code_execution_output"`

              default: code_execution_output

            - `file_id: string`

          - `return_code: number`

          - `stderr: string`

          - `stdout: string`

        - `EncryptedCodeExecutionResultBlock object`

          The output and exit code of Python code that Claude ran with the code execution tool, with standard output in encrypted form.

          The API returns this block in place of `code_execution_result` when the code called the web search tool.

          See the [programmatic tool calling guide](https://platform.claude.com/docs/en/agents-and-tools/tool-use/programmatic-tool-calling?sdk=http) to learn more about programmatic tool calling.

          - `type: "encrypted_code_execution_result"`

            default: encrypted_code_execution_result

          - `content: array of CodeExecutionOutputBlock`

            - `type: "code_execution_output"`

              default: code_execution_output

            - `file_id: string`

          - `encrypted_stdout: string`

          - `return_code: number`

          - `stderr: string`

      - `tool_use_id: string`

        pattern: ^srvtoolu_[a-zA-Z0-9_]+$

    - `BashCodeExecutionToolResultBlock object`

      - `type: "bash_code_execution_tool_result"`

        default: bash_code_execution_tool_result

      - `content: BashCodeExecutionToolResultErrorObject or BashCodeExecutionResultBlock`

        - `BashCodeExecutionToolResultErrorObject object`

          - `type: "bash_code_execution_tool_result_error"`

            default: bash_code_execution_tool_result_error

          - `error_code: BashCodeExecutionToolResultErrorCode`

            - `"invalid_tool_input"`

            - `"unavailable"`

            - `"too_many_requests"`

            - `"execution_time_exceeded"`

            - `"output_file_too_large"`

        - `BashCodeExecutionResultBlock object`

          - `type: "bash_code_execution_result"`

            default: bash_code_execution_result

          - `content: array of BashCodeExecutionOutputBlock`

            - `type: "bash_code_execution_output"`

              default: bash_code_execution_output

            - `file_id: string`

          - `return_code: number`

          - `stderr: string`

          - `stdout: string`

      - `tool_use_id: string`

        pattern: ^srvtoolu_[a-zA-Z0-9_]+$

    - `TextEditorCodeExecutionToolResultBlock object`

      - `type: "text_editor_code_execution_tool_result"`

        default: text_editor_code_execution_tool_result

      - `content: TextEditorCodeExecutionToolResultErrorObject or TextEditorCodeExecutionViewResultBlock or TextEditorCodeExecutionCreateResultBlock or TextEditorCodeExecutionStrReplaceResultBlock`

        - `TextEditorCodeExecutionToolResultErrorObject object`

          - `type: "text_editor_code_execution_tool_result_error"`

            default: text_editor_code_execution_tool_result_error

          - `error_code: TextEditorCodeExecutionToolResultErrorCode`

            - `"invalid_tool_input"`

            - `"unavailable"`

            - `"too_many_requests"`

            - `"execution_time_exceeded"`

            - `"file_not_found"`

          - `error_message: string or null`

        - `TextEditorCodeExecutionViewResultBlock object`

          - `type: "text_editor_code_execution_view_result"`

            default: text_editor_code_execution_view_result

          - `content: string`

          - `file_type: "text" or "image" or "pdf"`

            - `"text"`

            - `"image"`

            - `"pdf"`

          - `num_lines: number or null`

          - `start_line: number or null`

          - `total_lines: number or null`

        - `TextEditorCodeExecutionCreateResultBlock object`

          - `type: "text_editor_code_execution_create_result"`

            default: text_editor_code_execution_create_result

          - `is_file_update: boolean`

        - `TextEditorCodeExecutionStrReplaceResultBlock object`

          - `type: "text_editor_code_execution_str_replace_result"`

            default: text_editor_code_execution_str_replace_result

          - `lines: array of string or null`

          - `new_lines: number or null`

          - `new_start: number or null`

          - `old_lines: number or null`

          - `old_start: number or null`

      - `tool_use_id: string`

        pattern: ^srvtoolu_[a-zA-Z0-9_]+$

    - `ToolSearchToolResultBlock object`

      - `type: "tool_search_tool_result"`

        default: tool_search_tool_result

      - `content: ToolSearchToolResultErrorObject or ToolSearchToolSearchResultBlock`

        - `ToolSearchToolResultErrorObject object`

          - `type: "tool_search_tool_result_error"`

            default: tool_search_tool_result_error

          - `error_code: ToolSearchToolResultErrorCode`

            - `"invalid_tool_input"`

            - `"unavailable"`

            - `"too_many_requests"`

            - `"execution_time_exceeded"`

          - `error_message: string or null`

        - `ToolSearchToolSearchResultBlock object`

          - `type: "tool_search_tool_search_result"`

            default: tool_search_tool_search_result

          - `tool_references: array of ToolReferenceBlock`

            - `type: "tool_reference"`

              default: tool_reference

            - `tool_name: string`

              minLength: 1, maxLength: 256, pattern: ^[a-zA-Z0-9_-]{1,256}$

      - `tool_use_id: string`

        pattern: ^srvtoolu_[a-zA-Z0-9_]+$

    - `ContainerUploadBlock object`

      Response model for a file uploaded to the container.

      - `type: "container_upload"`

        default: container_upload

      - `file_id: string`

  - `diagnostics: Diagnostics or null`

    Request-level diagnostics. `null` when the request did not supply `diagnostics`, or when it did and no prompt-cache divergence was detected.

    - `cache_miss_reason: CacheMissReason or null`

      Explains why the prompt cache could not fully reuse the prefix from the request identified by `diagnostics.previous_message_id`. `null` means diagnosis is still pending — the response was serialized before the background comparison completed.

      - `CacheMissModelChanged object`

        A `cache_miss_reason` for a request whose `model` or `speed` differs from the previous request's.

        See the [cache diagnostics guide](https://platform.claude.com/docs/en/build-with-claude/cache-diagnostics?sdk=http#cache-miss-reason-types) to learn what to change for each reason.

        - `type: "model_changed"`

          default: model_changed

        - `cache_missed_input_tokens: number`

          Approximate number of input tokens that would have been read from cache had the prefix matched the previous request.

      - `CacheMissSystemChanged object`

        A `cache_miss_reason` for a request whose `system` differs from the previous request's.

        See the [cache diagnostics guide](https://platform.claude.com/docs/en/build-with-claude/cache-diagnostics?sdk=http#cache-miss-reason-types) to learn what to change for each reason.

        - `type: "system_changed"`

          default: system_changed

        - `cache_missed_input_tokens: number`

          Approximate number of input tokens that would have been read from cache had the prefix matched the previous request.

      - `CacheMissToolsChanged object`

        A `cache_miss_reason` for a request whose `tools` differ from the previous request's, for example because tools were added, removed, or reordered.

        See the [cache diagnostics guide](https://platform.claude.com/docs/en/build-with-claude/cache-diagnostics?sdk=http#cache-miss-reason-types) to learn what to change for each reason.

        - `type: "tools_changed"`

          default: tools_changed

        - `cache_missed_input_tokens: number`

          Approximate number of input tokens that would have been read from cache had the prefix matched the previous request.

      - `CacheMissMessagesChanged object`

        A `cache_miss_reason` for a request whose `messages` differ from the previous request's in an earlier entry, instead of only having entries appended. The `model`, `system`, and `tools` match.

        See the [cache diagnostics guide](https://platform.claude.com/docs/en/build-with-claude/cache-diagnostics?sdk=http#cache-miss-reason-types) to learn what to change for each reason.

        - `type: "messages_changed"`

          default: messages_changed

        - `cache_missed_input_tokens: number`

          Approximate number of input tokens that would have been read from cache had the prefix matched the previous request.

      - `CacheMissPreviousMessageNotFound object`

        A `cache_miss_reason` for when the API doesn't have a stored record of the request that `diagnostics.previous_message_id` references.

        This doesn't mean that this request changed.

        See the [cache diagnostics guide](https://platform.claude.com/docs/en/build-with-claude/cache-diagnostics?sdk=http#cache-miss-reason-types) to learn what to change for each reason.

        - `type: "previous_message_not_found"`

          default: previous_message_not_found

      - `CacheMissUnavailable object`

        A `cache_miss_reason` for when the API can't give a diagnosis. The request itself was processed normally.

        This includes a request whose `model`, `system`, and `tools` match the previous request's but whose other prompt-affecting parameters, such as `thinking` or `tool_choice`, differ.

        See the [cache diagnostics guide](https://platform.claude.com/docs/en/build-with-claude/cache-diagnostics?sdk=http#cache-miss-reason-types) to learn what to change for each reason.

        - `type: "unavailable"`

          default: unavailable

  - `model: Model`

    The model that will complete your prompt.

    See [models](https://docs.anthropic.com/en/docs/models-overview) for additional details and options.

    - `"claude-opus-5-6"`

      Powerful intelligence for coding, knowledge work, and long-running agents

    - `"claude-sonnet-5-6"`

      Efficient model for coding and agents

    - `"claude-fable-5-2"`

      Built for the most ambitious work in coding, enterprise workflows, and the sciences

    - `"claude-mythos-5-2"`

      Built for the most demanding cybersecurity and life sciences research, available through verification programs

    - `"claude-haiku-5-5"`

      Fastest model for high-volume, real-time tasks

    - `"claude-sonnet-5-5"`

      Efficient model for coding and agents

    - `"claude-fable-5-1"`

      Frontier intelligence for ambitious tasks across coding, scientific discovery, and enterprise workflows

    - `"claude-opus-5-5"`

      Powerful intelligence for coding, knowledge work, and long-running agents

    - `"claude-mythos-5-1"`

      Our most capable model for cybersecurity and biology research, available through trusted access programs

    - `"claude-sonnet-5"`

      Efficient model for coding and agents

    - `"claude-fable-5"`

      Next generation of intelligence for the hardest knowledge work and coding problems

    - `"claude-mythos-5"`

      Most capable model for cybersecurity and biology research

    - `"claude-opus-5"`

      Powerful intelligence for long-running agents and coding

    - `"claude-opus-4-8"`

      Powerful intelligence for long-running agents and coding

    - `"claude-opus-4-7"`

      Powerful intelligence for long-running agents and coding

    - `"claude-opus-4-6"`

      Powerful intelligence for long-running agents and coding

    - `"claude-sonnet-4-6"`

      Best combination of speed and intelligence

    - `"claude-haiku-4-5"`

    - `"claude-haiku-4-5-20251001"`

    - `"claude-opus-4-5"`

      **Deprecated**: Will reach end-of-life on January 22, 2027. Please migrate to claude-opus-5-5. Visit https://docs.anthropic.com/en/docs/resources/model-deprecations for more information.

      Powerful intelligence for long-running agents and coding

    - `"claude-opus-4-5-20251101"`

      **Deprecated**: Will reach end-of-life on January 22, 2027. Please migrate to claude-opus-5-5. Visit https://docs.anthropic.com/en/docs/resources/model-deprecations for more information.

      Powerful intelligence for long-running agents and coding

    - `string`

  - `role: "assistant"`

    Conversational role of the generated message.

    This will always be `"assistant"`.

    default: assistant

  - `stop_details: RefusalStopDetails or null`

    Structured information about why model output stopped.

    This is `null` when the `stop_reason` has no additional detail to report.

    - `type: "refusal"`

      default: refusal

    - `category: "cyber" or "bio" or "frontier_llm" or 3 more or null`

      The policy category that triggered the refusal.

      `null` when the refusal doesn't map to a named category.

      - `"cyber"`

        The request could enable cyber harm, such as malware or exploit development. Benign cybersecurity work can also trigger this category.

      - `"bio"`

        The request could enable biological harm, such as dangerous lab methods. Beneficial life sciences work can also trigger this category.

      - `"frontier_llm"`

        The request may involve work that could speed up frontier AI development. Adjacent AI research work can also trigger this category.

      - `"reasoning_extraction"`

        The request asks the model to reproduce its internal reasoning in the response text. To get reasoning in a structured form instead, use [adaptive thinking](https://platform.claude.com/docs/en/build-with-claude/adaptive-thinking?sdk=http).

      - `"general_harms"`

        The request could be related to an area that was determined as harmful. Benign work might sometimes trigger this category.

      - `"cryptanalysis"`

        The request could help with research aimed at breaking widely used cryptography deployed in real-world systems, including legacy or deprecated schemes, or at solving the math problems that this cryptography relies on. Benign math and cybersecurity work can also trigger this category.

    - `explanation: string or null`

      Human-readable explanation of the refusal.

      This text is not guaranteed to be stable. `null` when no explanation is available for the category.

  - `stop_reason: StopReason or null`

    The reason the response stopped.

    Possible values:

    * `"end_turn"`: The model reached a natural stopping point.
    * `"max_tokens"`: The response reached your `max_tokens` limit or the model's maximum.
    * `"stop_sequence"`: The model generated one of your `stop_sequences`.
    * `"tool_use"`: The model called one or more tools.
    * `"pause_turn"`: The API paused a long-running turn. To continue, send the response back as-is in another request.
    * `"refusal"`: Streaming classifiers intervened to handle a possible policy violation.
    * `"model_context_window_exceeded"`: The model reached its context window limit.
    * `"schema_enforcement_failed"`: The model's output didn't match the schema of your output format or strict tool. Discard the response, and don't run its tool calls.

    This value is null only in the `message_start` event of a streaming response.

    - `"end_turn"`

    - `"max_tokens"`

    - `"stop_sequence"`

    - `"tool_use"`

    - `"pause_turn"`

    - `"refusal"`

    - `"model_context_window_exceeded"`

    - `"schema_enforcement_failed"`

  - `stop_sequence: string or null`

    Which custom stop sequence was generated, if any.

    This value will be a non-null string if one of your custom stop sequences was generated.

  - `usage: Usage`

    Billing and rate-limit usage.

    Anthropic's API bills and rate-limits by token counts, as tokens represent the underlying cost to our systems.

    Under the hood, the API transforms requests into a format suitable for the model. The model's output then goes through a parsing stage before becoming an API response. As a result, the token counts in `usage` will not match one-to-one with the exact visible content of an API request or response.

    For example, `output_tokens` will be non-zero, even for an empty string response from Claude.

    Total input tokens in a request is the summation of `input_tokens`, `cache_creation_input_tokens`, and `cache_read_input_tokens`.

    - `cache_creation: CacheCreation or null`

      Breakdown of cached tokens by TTL

      - `ephemeral_1h_input_tokens: number`

        The number of input tokens used to create the 1 hour cache entry.

        default: 0, minimum: 0

      - `ephemeral_5m_input_tokens: number`

        The number of input tokens used to create the 5 minute cache entry.

        default: 0, minimum: 0

    - `cache_creation_input_tokens: number or null`

      The number of input tokens used to create the cache entry.

      minimum: 0

    - `cache_read_input_tokens: number or null`

      The number of input tokens read from the cache.

      minimum: 0

    - `inference_geo: string or null`

      The geographic region where inference was performed for this request.

    - `input_tokens: number`

      The number of input tokens which were used.

      minimum: 0

    - `output_tokens: number`

      The number of output tokens which were used.

      minimum: 0

    - `output_tokens_details: OutputTokensDetails or null`

      Breakdown of output tokens by category.

      `output_tokens` remains the inclusive, authoritative total used for billing.
      This object provides a read-only decomposition for observability — for example,
      how many of the billed output tokens were spent on internal reasoning that may
      have been summarized before being returned to you.

      - `thinking_tokens: number`

        Number of output tokens the model generated as internal reasoning, including
        the thinking-block delimiter tokens.

        Reflects the raw reasoning the model produced, not the (possibly shorter)
        summarized thinking text returned in the response body. It may differ from the model's exact
        generation count by a small number of tokens. Always ≤ `output_tokens`;
        `output_tokens - thinking_tokens` approximates the non-reasoning output.

        default: 0, minimum: 0

    - `server_tool_use: ServerToolUsage or null`

      The number of server tool requests.

      - `web_fetch_requests: number`

        The number of web fetch tool requests.

        default: 0, minimum: 0

      - `web_search_requests: number`

        The number of web search tool requests.

        default: 0, minimum: 0

    - `service_tier: "standard" or "priority" or "batch" or null`

      If the request used the priority, standard, or batch tier.

      - `"standard"`

      - `"priority"`

      - `"batch"`

    - `speed: "standard" or "fast" or null`

      The inference speed mode used for this request.

      - `"standard"`

      - `"fast"`

- `RawMessageStreamEvent = RawMessageStartEvent or RawMessageDeltaEvent or RawMessageStopEvent or 3 more`

  - `RawMessageStartEvent object`

    - `type: "message_start"`

      default: message_start

    - `message: Message`

  - `RawMessageDeltaEvent object`

    - `type: "message_delta"`

      default: message_delta

    - `delta: object`

      - `container: Container or null`

        Information about the container used in this request.

        This will be non-null if a container tool (e.g. code execution) was used.

      - `stop_details: RefusalStopDetails or null`

        Structured information about why model output stopped.

        This is `null` when the `stop_reason` has no additional detail to report.

      - `stop_reason: StopReason or null`

      - `stop_sequence: string or null`

    - `usage: MessageDeltaUsage`

      Billing and rate-limit usage.

      Anthropic's API bills and rate-limits by token counts, as tokens represent the underlying cost to our systems.

      Under the hood, the API transforms requests into a format suitable for the model. The model's output then goes through a parsing stage before becoming an API response. As a result, the token counts in `usage` will not match one-to-one with the exact visible content of an API request or response.

      For example, `output_tokens` will be non-zero, even for an empty string response from Claude.

      Total input tokens in a request is the summation of `input_tokens`, `cache_creation_input_tokens`, and `cache_read_input_tokens`.

      - `cache_creation_input_tokens: number or null`

        The cumulative number of input tokens used to create the cache entry.

        minimum: 0

      - `cache_read_input_tokens: number or null`

        The cumulative number of input tokens read from the cache.

        minimum: 0

      - `input_tokens: number or null`

        The cumulative number of input tokens which were used.

        minimum: 0

      - `output_tokens: number`

        The cumulative number of output tokens which were used.

      - `output_tokens_details: OutputTokensDetails or null`

        Breakdown of output tokens by category.

        `output_tokens` remains the inclusive, authoritative total used for billing.
        This object provides a read-only decomposition for observability — for example,
        how many of the billed output tokens were spent on internal reasoning that may
        have been summarized before being returned to you.

      - `server_tool_use: ServerToolUsage or null`

        The number of server tool requests.

  - `RawMessageStopEvent object`

    - `type: "message_stop"`

      default: message_stop

  - `RawContentBlockStartEvent object`

    - `type: "content_block_start"`

      default: content_block_start

    - `content_block: TextBlock or ThinkingBlock or RedactedThinkingBlock or 9 more`

      - `TextBlock object`

      - `ThinkingBlock object`

      - `RedactedThinkingBlock object`

      - `ToolUseBlock object`

      - `ServerToolUseBlock object`

      - `WebSearchToolResultBlock object`

      - `WebFetchToolResultBlock object`

      - `CodeExecutionToolResultBlock object`

      - `BashCodeExecutionToolResultBlock object`

      - `TextEditorCodeExecutionToolResultBlock object`

      - `ToolSearchToolResultBlock object`

      - `ContainerUploadBlock object`

        Response model for a file uploaded to the container.

    - `index: number`

  - `RawContentBlockDeltaEvent object`

    - `type: "content_block_delta"`

      default: content_block_delta

    - `delta: RawContentBlockDelta`

      - `TextDelta object`

        - `type: "text_delta"`

          default: text_delta

        - `text: string`

      - `InputJSONDelta object`

        - `type: "input_json_delta"`

          default: input_json_delta

        - `partial_json: string`

      - `CitationsDelta object`

        - `type: "citations_delta"`

          default: citations_delta

        - `citation: CitationCharLocation or CitationPageLocation or CitationContentBlockLocation or 2 more`

          - `CitationCharLocation object`

          - `CitationPageLocation object`

          - `CitationContentBlockLocation object`

          - `CitationsWebSearchResultLocation object`

          - `CitationsSearchResultLocation object`

      - `ThinkingDelta object`

        - `type: "thinking_delta"`

          default: thinking_delta

        - `thinking: string`

          The incremental `thinking` text for this content block. Concatenate the `thinking` values of successive `thinking_delta` events to assemble the block's full `thinking` value.

      - `SignatureDelta object`

        - `type: "signature_delta"`

          default: signature_delta

        - `signature: string`

          The `signature` for this thinking block: an opaque value used to verify that the block was generated by Claude when it is passed back to the API. Delivered in a `signature_delta` event just before the block's `content_block_stop` event.

    - `index: number`

  - `RawContentBlockStopEvent object`

    - `type: "content_block_stop"`

      default: content_block_stop

    - `index: number`

## Errors

Any method can also return the general [HTTP errors](https://platform.claude.com/docs/en/api/errors?sdk=http).

Each code below is the value of `error.details.error_code` in the response body.

On a streaming call, the errors listed below apply when the API rejects the request before the stream starts. Once the stream has started, the response status is already 200, so a later error comes through the stream, with no status of its own. To identify it, use `error.details.error_code` if the error has one, and `error.type` if not.

- `access_transparency_not_approved` (HTTP status 400)

  Access Transparency applies to this request, and Anthropic has not approved Access Transparency for the request's user profile or, if there is none, for the organization. Use an approved user profile, use a workspace without Access Transparency if your organization has one, or contact Anthropic support.

- `available_tools_limit_exceeded` (HTTP status 400)

  The tools available after a message exceed a limit on their number or their size.

- `claude_code_key_creator_not_member` (HTTP status 400)

  The API key belongs to the Claude Code workspace, and the user who created it is no longer a member of the organization or of that workspace.

- `claude_code_version_too_old` (HTTP status 400)

  The request comes from a Claude Code version older than the minimum that the requested model or the organization requires. Update Claude Code, then retry.

- `cmek_key_disabled` (HTTP status 400)

  The workspace's customer-managed encryption key is disabled or revoked. Re-enable the key, then retry.

- `cmek_key_network_blocked` (HTTP status 400)

  The key management service's network access controls blocked the request to the workspace's customer-managed encryption key. The key itself may be healthy.

- `cmek_not_approved` (HTTP status 400)

  Anthropic has not approved customer-managed encryption keys for the organization, project or user profile this request applies to, or has paused or withdrawn its approval. If you did not expect this, contact Anthropic.

- `compaction_block_ambiguous` (HTTP status 400)

  `messages` holds more than one `compaction` block with content. Send only the block the conversation returned last.

- `compaction_block_misplaced` (HTTP status 400)

  The `compaction` block is not the first block of the conversation, or is in a `system` message.

- `compaction_content_mismatch` (HTTP status 400)

  The `compaction` block's `content` differs from the text its `signature` recorded.

- `compaction_incomplete_turn` (HTTP status 400)

  The compaction request ends on an `assistant` turn that is not finished.

- `compaction_nothing_to_summarize` (HTTP status 400)

  `messages` holds no `user` or `assistant` content to summarize or adopt.

- `compaction_signature_invalid` (HTTP status 400)

  The `compaction` block's `signature` does not verify.

- `compaction_too_many_tool_references` (HTTP status 400)

  The conversation references more distinct tools than a `compaction` block can record.

- `compaction_tool_changes_mismatch` (HTTP status 400)

  The `compaction` block's `tool_changes` differs from what was returned with the block.

- `document_text_limit_exceeded` (HTTP status 400)

  The request's PDFs hold too much text, or its cited documents and web search results could be split into too many sentences. Send less text.

- `domain_not_allowed` (HTTP status 400)

  The `allowed_domains` list for a web search or web fetch tool includes a domain that these tools aren't allowed to use for this request. Remove the entries listed in this error's `domains` field from `allowed_domains`, then retry.

- `human_review_exemption_not_approved` (HTTP status 400)

  Human review is off for this request, and Anthropic has not approved that for the user profile the request names or, if none is named or attached to the workspace, for the organization. Name an approved user profile, use a workspace with human review on, or contact Anthropic support.

- `image_dimensions_too_large` (HTTP status 400)

  The longest side of one or more images in the request exceeds the image size limit. Scale each image in `paths` so that neither side exceeds `max_side_length_pixels`, or remove it, then retry.

- `inference_geo_required` (HTTP status 400)

  The request sets no `inference_geo`, and its workspace has no default inference geo that the request can use. Set `inference_geo` on the request, or set the workspace's default.

- `media_download_failed` (HTTP status 400)

  One or more images or documents in the request could not be downloaded from their URLs, and trying again is not expected to help. Fix the URL of each block in `paths`, send its content another way, or remove it, then retry.

- `media_processing_failed` (HTTP status 400)

  The content of one or more images or documents in the request is corrupt, is not the kind of file that the block takes, or cannot be rendered. Replace or remove each block in `paths`, then retry. Token counting stops at the first PDF that fails, and then lists only that block.

- `organization_on_hold` (HTTP status 400)

  Anthropic has disabled the organization for trust and safety reasons. An organization disabled for any other reason, such as billing, does not get this code. `appeal_url`, when present, is where the organization can appeal.

- `organization_url_fetch_disabled` (HTTP status 400)

  Anthropic has turned off URL image and document sources, the `web_fetch` tool and `mcp_servers` for the organization, so the request cannot use them.

- `request_body_encoding_invalid` (HTTP status 400)

  The request body is not valid for its `Content-Encoding`.

- `request_body_encoding_unsupported` (HTTP status 400)

  The request's `Content-Encoding` is not supported.

- `request_json_values_limit_exceeded` (HTTP status 400)

  The request body holds more JSON values than the limit. Each string, number, boolean, null, array and object counts, at any depth; object keys do not. Send a request with fewer values.

- `storage_not_approved` (HTTP status 400)

  Anthropic has not approved keeping data in a customer-owned storage bucket for the organization, project or user profile this request applies to, or has paused or withdrawn its approval. If you did not expect this, contact Anthropic.

- `thread_already_continued` (HTTP status 400)

  The response that `previous_message_id` names has already been continued, and each response can be continued only once. Continue from the Thread's most recent response `id`.

- `thread_continue_in_flight` (HTTP status 400)

  Another request is still continuing from the same `previous_message_id`. Wait for it to complete and continue from its response `id`, or replay the full conversation with `thread: {"type": "create"}`.

- `thread_fingerprint_mismatch` (HTTP status 400)

  A field that must stay the same across a Thread's turns differs from the value stored with the Thread; the message names each such field. Send the stored values, or replay the full conversation with `thread: {"type": "create"}` to change them.

- `thread_unsupported_request` (HTTP status 400)

  The request combines `thread` with a request field or an organization setting that Threads do not support; `unsupported`, when present, names it. Send the full conversation without `thread`, or change that field.

- `tool_name_conflict` (HTTP status 400)

  A tool made available in `messages` takes a name that an available tool of another kind, or of another MCP server, already holds.

- `tool_reference_unresolved` (HTTP status 400)

  A tool change or MCP tool listing references a tool or MCP server that is not defined at that position in the conversation.

- `user_profile_required` (HTTP status 400)

  The request sets `billing_policy.bill_to` to `"user_profile"` but names no user profile. Name the profile to bill in the `anthropic-user-profile-id` header.

- `linked_organization_billing_unavailable` (HTTP status 402)

  Anthropic cannot currently bill the organization linked to the request's user profile, for a reason that lies with that organization's own account. The response does not say what the reason is.

- `linked_organization_spend_limit_reached` (HTTP status 402)

  The organization linked to the request's user profile has reached a spend limit that it set, or lacks credit for the request. The response does not say which applies.

- `linked_billing_required` (HTTP status 403)

  The organization can only send requests that are billed to a customer through Linked billing. This request doesn't bill a user profile, or it bills one that's linked to the organization itself. Set `billing_policy.bill_to` to `"user_profile"` and name the customer's user profile in the `anthropic-user-profile-id` header.

- `organization_media_urls_disabled` (HTTP status 403)

  An admin of the organization has turned off URL sources in the Console, so the request cannot give an image or document by URL.

- `permission_not_held` (HTTP status 403)

  The user or service account that the request acts for doesn't have a permission that the request needs. An organization admin can give them a role that includes it.

- `user_profile_billing_not_authorized` (HTTP status 403)

  The customer that the request's user profile represents has not authorized the caller to bill them, or the authorization that the request's credential uses has ended. The response does not say which applies.

- `user_profile_not_billable` (HTTP status 403)

  The request's user profile cannot be billed. The response gives no more specific error code and does not say what the reason is.

- `thread_not_found` (HTTP status 404)

  No usable Thread state was found for `previous_message_id`. Replay the full conversation with `thread: {"type": "create"}` to start a new Thread.

- `skill_read_blocked_undecryptable` (HTTP status 409)

  A custom skill the request names is stored under an encryption key state the workspace cannot currently decrypt.

- `request_body_too_large_after_decoding` (HTTP status 413)

  The compressed request body exceeds the request size limit once decoded.

- `contract_spend_limit_reached` (HTTP status 429)

  The organization has reached the spend limit of its contract.

- `enforced_spend_limit_reached` (HTTP status 429)

  The organization has crossed the monthly API usage threshold of its API tier.

- `ramp_limit_exceeded` (HTTP status 429)

  The request would exceed a ramp limit, which caps how fast usage can grow. Retry after the time in the `retry-after` header.

- `schema_compilation_rate_limit_exceeded` (HTTP status 429)

  The request's JSON schemas can't be compiled now, usually because the organization reached its schema compilation limit. Retry after the time in the `retry-after` header.

- `authorization_check_inconclusive` (HTTP status 503)

  A required authorization check could not be completed for this request, and retrying will not help. Contact Anthropic support.

- `authorization_check_unavailable` (HTTP status 503)

  One of the organization's approvals from Anthropic could not be read right now, so nothing was done. Retry, after the `Retry-After` delay if the response gives one.

- `cmek_key_unreachable` (HTTP status 503)

  The workspace's customer-managed encryption key could not be reached. Retry the request; if this continues, check that the key is available in your key management service, or contact Anthropic support.

- `storage_not_ready` (HTTP status 503)

  This workspace's storage isn't ready. Try again in a minute. If it still isn't ready after 10 minutes, check its status under Storage destinations in the Claude Console, then contact your Anthropic account team.

- `compaction_unavailable` (HTTP status 529)

  The compaction could not be completed for a transient server reason. Retry the request.

## Example

```bash
curl https://api.anthropic.com/v1/messages \
    -H 'Content-Type: application/json' \
    -H 'anthropic-version: 2026-10-21' \
    -H "Authorization: Bearer $ANTHROPIC_API_KEY" \
    --max-time 600 \
    -d '{
          "max_tokens": 1024,
          "messages": [
            {
              "content": "Hello, world",
              "role": "user"
            }
          ],
          "model": "claude-opus-5-5",
          "stream": false,
          "system": [
            {
              "text": "Today'\''s date is 2024-06-01.",
              "type": "text"
            }
          ],
          "thinking": {
            "type": "adaptive"
          },
          "tools": [
            {
              "input_schema": {
                "type": "object",
                "properties": {
                  "location": {
                    "description": "The city and state, e.g. San Francisco, CA",
                    "type": "string"
                  },
                  "unit": {
                    "description": "Unit for the output - one of (celsius, fahrenheit)",
                    "type": "string"
                  }
                },
                "required": [
                  "location"
                ]
              },
              "name": "name"
            }
          ]
        }'
```

### Response (200)

```json
{
  "id": "msg_013Zva2CMHLNnXjNJJKqJ2EF",
  "container": {
    "id": "container_011CpZohnwH4vuy7gazohgSP",
    "expires_at": "2019-12-27T18:11:19.117Z",
    "skills": [
      {
        "skill_id": "pdf",
        "type": "anthropic",
        "version": "latest"
      }
    ]
  },
  "content": [
    {
      "citations": null,
      "text": "Hi! My name is Claude.",
      "type": "text"
    }
  ],
  "diagnostics": null,
  "model": "claude-opus-5-5",
  "role": "assistant",
  "stop_details": null,
  "stop_reason": "end_turn",
  "stop_sequence": null,
  "type": "message",
  "usage": {
    "cache_creation": {
      "ephemeral_1h_input_tokens": 0,
      "ephemeral_5m_input_tokens": 0
    },
    "cache_creation_input_tokens": 2051,
    "cache_read_input_tokens": 2051,
    "inference_geo": "global",
    "input_tokens": 2095,
    "output_tokens": 503,
    "output_tokens_details": {
      "thinking_tokens": 0
    },
    "server_tool_use": {
      "web_fetch_requests": 2,
      "web_search_requests": 0
    },
    "service_tier": "standard",
    "speed": "standard"
  }
}
```

## Example (Amazon Bedrock)

```bash
curl https://bedrock-mantle.$AWS_REGION.api.aws/anthropic/v1/messages \
    -H 'Content-Type: application/json' \
    -H 'anthropic-version: 2026-10-21' \
    --aws-sigv4 "aws:amz:$AWS_REGION:bedrock-mantle" \
    --user "$AWS_ACCESS_KEY_ID:$AWS_SECRET_ACCESS_KEY" \
    -H "x-amz-security-token: $AWS_SESSION_TOKEN" \
    --max-time 600 \
    -d '{
          "max_tokens": 1024,
          "messages": [
            {
              "content": "Hello, world",
              "role": "user"
            }
          ],
          "model": "anthropic.claude-opus-5-5",
          "stream": false,
          "system": [
            {
              "text": "Today'\''s date is 2024-06-01.",
              "type": "text"
            }
          ],
          "thinking": {
            "type": "adaptive"
          },
          "tools": [
            {
              "input_schema": {
                "type": "object",
                "properties": {
                  "location": {
                    "description": "The city and state, e.g. San Francisco, CA",
                    "type": "string"
                  },
                  "unit": {
                    "description": "Unit for the output - one of (celsius, fahrenheit)",
                    "type": "string"
                  }
                },
                "required": [
                  "location"
                ]
              },
              "name": "name"
            }
          ]
        }'
```

## Example (Claude Platform on AWS)

```bash
curl https://aws-external-anthropic.$AWS_REGION.api.aws/v1/messages \
    -H 'Content-Type: application/json' \
    -H 'anthropic-version: 2026-10-21' \
    --aws-sigv4 "aws:amz:$AWS_REGION:aws-external-anthropic" \
    --user "$AWS_ACCESS_KEY_ID:$AWS_SECRET_ACCESS_KEY" \
    -H "x-amz-security-token: $AWS_SESSION_TOKEN" \
    -H "anthropic-workspace-id: $ANTHROPIC_AWS_WORKSPACE_ID" \
    --max-time 600 \
    -d '{
          "max_tokens": 1024,
          "messages": [
            {
              "content": "Hello, world",
              "role": "user"
            }
          ],
          "model": "claude-opus-5-5",
          "stream": false,
          "system": [
            {
              "text": "Today'\''s date is 2024-06-01.",
              "type": "text"
            }
          ],
          "thinking": {
            "type": "adaptive"
          },
          "tools": [
            {
              "input_schema": {
                "type": "object",
                "properties": {
                  "location": {
                    "description": "The city and state, e.g. San Francisco, CA",
                    "type": "string"
                  },
                  "unit": {
                    "description": "Unit for the output - one of (celsius, fahrenheit)",
                    "type": "string"
                  }
                },
                "required": [
                  "location"
                ]
              },
              "name": "name"
            }
          ]
        }'
```

## Example (Google Cloud, Anthropic managed)

```bash
curl https://claude.googleapis.com/v1/projects/$ANTHROPIC_GOOGLE_CLOUD_PROJECT/locations/global/workspaces/$ANTHROPIC_GOOGLE_CLOUD_WORKSPACE_ID/invoke/v1/messages \
    -H 'Content-Type: application/json' \
    -H 'anthropic-version: 2026-10-21' \
    -H "Authorization: Bearer $(gcloud auth application-default print-access-token)" \
    --max-time 600 \
    -d '{
          "max_tokens": 1024,
          "messages": [
            {
              "content": "Hello, world",
              "role": "user"
            }
          ],
          "model": "claude-opus-5-5",
          "stream": false,
          "system": [
            {
              "text": "Today'\''s date is 2024-06-01.",
              "type": "text"
            }
          ],
          "thinking": {
            "type": "adaptive"
          },
          "tools": [
            {
              "input_schema": {
                "type": "object",
                "properties": {
                  "location": {
                    "description": "The city and state, e.g. San Francisco, CA",
                    "type": "string"
                  },
                  "unit": {
                    "description": "Unit for the output - one of (celsius, fahrenheit)",
                    "type": "string"
                  }
                },
                "required": [
                  "location"
                ]
              },
              "name": "name"
            }
          ]
        }'
```

## Example (Microsoft Foundry)

```bash
curl https://$ANTHROPIC_FOUNDRY_RESOURCE.services.ai.azure.com/anthropic/v1/messages \
    -H 'Content-Type: application/json' \
    -H 'anthropic-version: 2026-10-21' \
    -H "api-key: $ANTHROPIC_FOUNDRY_API_KEY" \
    --max-time 600 \
    -d '{
          "max_tokens": 1024,
          "messages": [
            {
              "content": "Hello, world",
              "role": "user"
            }
          ],
          "model": "claude-opus-5-5",
          "stream": false,
          "system": [
            {
              "text": "Today'\''s date is 2024-06-01.",
              "type": "text"
            }
          ],
          "thinking": {
            "type": "adaptive"
          },
          "tools": [
            {
              "input_schema": {
                "type": "object",
                "properties": {
                  "location": {
                    "description": "The city and state, e.g. San Francisco, CA",
                    "type": "string"
                  },
                  "unit": {
                    "description": "Unit for the output - one of (celsius, fahrenheit)",
                    "type": "string"
                  }
                },
                "required": [
                  "location"
                ]
              },
              "name": "name"
            }
          ]
        }'
```

## Example (Google Cloud, Google managed)

```bash
curl https://aiplatform.googleapis.com/v1/projects/$ANTHROPIC_VERTEX_PROJECT_ID/locations/global/publishers/anthropic/models/claude-opus-5-5:rawPredict \
    -H 'Content-Type: application/json' \
    -H "Authorization: Bearer $(gcloud auth application-default print-access-token)" \
    --max-time 600 \
    -d '{
          "anthropic_version": "2026-10-21",
          "max_tokens": 1024,
          "messages": [
            {
              "content": "Hello, world",
              "role": "user"
            }
          ],
          "stream": false,
          "system": [
            {
              "text": "Today'\''s date is 2024-06-01.",
              "type": "text"
            }
          ],
          "thinking": {
            "type": "adaptive"
          },
          "tools": [
            {
              "input_schema": {
                "type": "object",
                "properties": {
                  "location": {
                    "description": "The city and state, e.g. San Francisco, CA",
                    "type": "string"
                  },
                  "unit": {
                    "description": "Unit for the output - one of (celsius, fahrenheit)",
                    "type": "string"
                  }
                },
                "required": [
                  "location"
                ]
              },
              "name": "name"
            }
          ]
        }'
```