---
title: Create a Message Batch
url: https://platform.claude.com/docs/en/api/messages/batches/create
---

# Create a Message Batch

**POST** `/v1/messages/batches`

Send a batch of Message creation requests.

The Message Batches API can be used to process multiple Messages API requests at once. Once a Message Batch is created, it begins processing immediately. Batches can take up to 24 hours to complete.

Learn more about the Message Batches API in our [user guide](https://platform.claude.com/docs/en/build-with-claude/batch-processing?sdk=http)

## Headers

- `"anthropic-version": optional string`

  The version of the Claude API you want to use.

  Read more about versioning and our version history [here](https://platform.claude.com/docs/en/api/versioning?sdk=http).

- `"anthropic-user-profile-id": optional string`

  The user profile ID to attribute the requests in this batch to. Use when acting on behalf of a party other than your organization. Applies to every request in the batch; an individual request whose `user_profile_id` body field conflicts with this header is errored.

- `"anthropic-workspace-id": optional string`

  Optional header to select the Workspace for this request. The value is a Workspace ID (for example, `wrkspc_011CZkZaBF1tNoB5wlCeusgy`).

  Only needed for credentials that can act on more than one Workspace. A credential that belongs to a specific Workspace may omit it; if sent, it must match that Workspace.

## Body parameters

- `requests: array of object`

  List of requests for prompt completion. Each is an individual request to create a Message.

  minItems: 1, maxItems: 100000

  - `custom_id: string`

    Developer-provided ID created for each request in a Message Batch. Useful for matching results to requests, as results may be given out of request order.

    Must be unique for each request within the Message Batch.

    minLength: 1, maxLength: 64, pattern: ^[a-zA-Z0-9_-]{1,64}$

  - `params: object`

    Messages API creation parameters for the individual request.

    See the [Messages API reference](https://platform.claude.com/docs/en/api/messages?sdk=http) for full documentation on available parameters.

    - `max_tokens: number`

      The maximum number of tokens to generate before stopping.

      Note that our models may stop _before_ reaching this maximum. The limit applies to each call to the requested model. A request that uses server tools can call the model more than once, so `usage.output_tokens` can exceed `max_tokens`.

      Set to `0` to populate the [prompt cache](https://platform.claude.com/docs/en/build-with-claude/prompt-caching?sdk=http#pre-warming-the-cache) without generating a response.

      Different models have different maximum values for this parameter.  See [models](https://platform.claude.com/docs/en/about-claude/models/overview?sdk=http) for details.

      minimum: 0

    - `messages: array of MessageParam`

      Input messages.

      Our models are trained to operate on alternating `user` and `assistant` conversational turns. When creating a new `Message`, you specify the prior conversational turns with the `messages` parameter, and the model then generates the next `Message` in the conversation. Consecutive `user` or `assistant` turns in your request will be combined into a single turn.

      Each input message must be an object with a `role` and `content`. You can specify a single `user`-role message, or you can include multiple `user` and `assistant` messages.

      If the final message uses the `assistant` role, the response content will continue immediately from the content in that message. This can be used to constrain part of the model's response. This is called prefill. On models that don't support prefill, creating a message that ends with a partial `assistant` response returns a 400 error. See [Prefill not supported](https://platform.claude.com/docs/en/api/errors?sdk=http#prefill-not-supported).

      Example with a single `user` message:

      ```json
      [{"role": "user", "content": "Hello, Claude"}]
      ```

      Example with multiple conversational turns:

      ```json
      [
        {"role": "user", "content": "Hello there."},
        {"role": "assistant", "content": "Hi, I'm Claude. How can I help you?"},
        {"role": "user", "content": "Can you explain LLMs in plain English?"},
      ]
      ```

      Example with a partially-filled response from Claude, for models that support prefill:

      ```json
      [
        {"role": "user", "content": "What's the Greek name for Sun? (A) Sol (B) Helios (C) Sun"},
        {"role": "assistant", "content": "The best answer is ("},
      ]
      ```

      Each input message `content` may be either a single `string` or an array of content blocks, where each block has a specific `type`. Using a `string` for `content` is shorthand for an array of one content block of type `"text"`. The following input messages are equivalent:

      ```json
      {"role": "user", "content": "Hello, Claude"}
      ```

      ```json
      {"role": "user", "content": [{"type": "text", "text": "Hello, Claude"}]}
      ```

      See [input examples](https://platform.claude.com/docs/en/build-with-claude/working-with-messages?sdk=http).

      Note that if you want to include a [system prompt](https://platform.claude.com/docs/en/build-with-claude/prompt-engineering/claude-prompting-best-practices?sdk=http#give-claude-a-role), you can use the top-level `system` parameter.

      There is a limit of 100,000 messages in a single request.

      - `UserMessageParam object`

        - `content: MessageContentParam`

          - `string`

          - `array of ContentBlockParam`

            - `TextBlockParam object`

              - `type: "text"`

              - `text: string`

                minLength: 1

              - `cache_control: optional CacheControlEphemeral or null`

                Create a cache control breakpoint at this content block.

                - `type: "ephemeral"`

                - `ttl: optional "5m" or "1h"`

                  The time-to-live for the cache control breakpoint.

                  This may be one the following values:

                  - `5m`: 5 minutes
                  - `1h`: 1 hour

                  Defaults to `5m`. See [prompt caching pricing](https://platform.claude.com/docs/en/build-with-claude/prompt-caching?sdk=http) for details.

                  - `"5m"`

                  - `"1h"`

              - `citations: optional array of TextCitationParam or null`

                - `CitationCharLocationParam object`

                  - `type: "char_location"`

                  - `cited_text: string`

                  - `document_index: number`

                    minimum: 0

                  - `document_title: string or null`

                    minLength: 1, maxLength: 500

                  - `end_char_index: number`

                  - `start_char_index: number`

                    minimum: 0

                - `CitationPageLocationParam object`

                  - `type: "page_location"`

                  - `cited_text: string`

                  - `document_index: number`

                    minimum: 0

                  - `document_title: string or null`

                    minLength: 1, maxLength: 500

                  - `end_page_number: number`

                  - `start_page_number: number`

                    minimum: 1

                - `CitationContentBlockLocationParam object`

                  - `type: "content_block_location"`

                  - `cited_text: string`

                    The full text of the cited block range, concatenated.

                    Always equals the contents of `content[start_block_index:end_block_index]` joined together. The text block is the minimal citable unit; this field is never a substring of a single block. Not counted toward output tokens, and not counted toward input tokens when sent back in subsequent turns.

                  - `document_index: number`

                    minimum: 0

                  - `document_title: string or null`

                    minLength: 1, maxLength: 500

                  - `end_block_index: number`

                    Exclusive 0-based end index of the cited block range in the source's `content` array.

                    Always greater than `start_block_index`; a single-block citation has `end_block_index = start_block_index + 1`.

                  - `start_block_index: number`

                    0-based index of the first cited block in the source's `content` array.

                    minimum: 0

                - `CitationWebSearchResultLocationParam object`

                  - `type: "web_search_result_location"`

                  - `cited_text: string`

                  - `encrypted_index: string`

                  - `title: string or null`

                    minLength: 1, maxLength: 512

                  - `url: string`

                    minLength: 1

                - `CitationSearchResultLocationParam object`

                  - `type: "search_result_location"`

                  - `cited_text: string`

                    The full text of the cited block range, concatenated.

                    Always equals the contents of `content[start_block_index:end_block_index]` joined together. The text block is the minimal citable unit; this field is never a substring of a single block. Not counted toward output tokens, and not counted toward input tokens when sent back in subsequent turns.

                  - `end_block_index: number`

                    Exclusive 0-based end index of the cited block range in the source's `content` array.

                    Always greater than `start_block_index`; a single-block citation has `end_block_index = start_block_index + 1`.

                  - `search_result_index: number`

                    0-based index of the cited search result among all `search_result` content blocks in the request, in the order they appear across messages and tool results.

                    Counted separately from `document_index`; server-side web search results are not included in this count.

                    minimum: 0

                  - `source: string`

                  - `start_block_index: number`

                    0-based index of the first cited block in the source's `content` array.

                    minimum: 0

                  - `title: string or null`

            - `ImageBlockParam object`

              - `type: "image"`

              - `source: Base64ImageSource or URLImageSource or FileImageSource`

                - `Base64ImageSource object`

                  - `type: "base64"`

                  - `data: string`

                    format: byte

                  - `media_type: "image/jpeg" or "image/png" or "image/gif" or "image/webp"`

                    - `"image/jpeg"`

                    - `"image/png"`

                    - `"image/gif"`

                    - `"image/webp"`

                - `URLImageSource object`

                  - `type: "url"`

                  - `url: string`

                - `FileImageSource object`

                  - `type: "file"`

                  - `file_id: string`

              - `cache_control: optional CacheControlEphemeral or null`

                Create a cache control breakpoint at this content block.

              - `transformations: optional ImageTransformationsParam or null`

                Configures the transformations the server applies to this image before the model observes it. Each key names a condition the server transforms images for; its value selects the transformation applied. Omitted keys keep their default behavior, and an empty object is equivalent to omitting the field.

                - `oversized_image: optional "downsize" or "error"`

                  What the server does when this image exceeds the model's maximum image size. `"downsize"` (the default) scales the image down to fit, which changes the dimensions the model observes without telling you. `"error"` instead rejects the request with a 400 error naming the image's dimensions and the largest dimensions that fit, so you can scale the image deliberately — your image is never silently scaled down.

                  - `"downsize"`

                  - `"error"`

            - `DocumentBlockParam object`

              - `type: "document"`

              - `source: Base64PDFSource or PlainTextSource or ContentBlockSource or 2 more`

                - `Base64PDFSource object`

                  - `type: "base64"`

                  - `data: string`

                    format: byte

                  - `media_type: "application/pdf"`

                - `PlainTextSource object`

                  - `type: "text"`

                  - `data: string`

                  - `media_type: "text/plain"`

                - `ContentBlockSource object`

                  - `type: "content"`

                  - `content: string or array of ContentBlockSourceContent`

                    - `string`

                    - `ContentBlockSourceContent = array of ContentBlockSourceContent`

                      - `TextBlockParam object`

                      - `ImageBlockParam object`

                - `URLPDFSource object`

                  - `type: "url"`

                  - `url: string`

                - `FileDocumentSource object`

                  - `type: "file"`

                  - `file_id: string`

              - `cache_control: optional CacheControlEphemeral or null`

                Create a cache control breakpoint at this content block.

              - `citations: optional CitationsConfigParam or null`

                - `enabled: optional boolean`

              - `context: optional string or null`

                minLength: 1

              - `title: optional string or null`

                minLength: 1, maxLength: 500

            - `SearchResultBlockParam object`

              - `type: "search_result"`

              - `content: array of TextBlockParam`

                - `type: "text"`

                - `text: string`

                  minLength: 1

                - `cache_control: optional CacheControlEphemeral or null`

                  Create a cache control breakpoint at this content block.

                - `citations: optional array of TextCitationParam or null`

              - `source: string`

              - `title: string`

              - `cache_control: optional CacheControlEphemeral or null`

                Create a cache control breakpoint at this content block.

              - `citations: optional CitationsConfigParam`

            - `ThinkingBlockParam object`

              - `type: "thinking"`

              - `signature: string`

                The `signature` value of this thinking block, exactly as returned by the API in a previous response. Used to verify that the block was generated by Claude.

                Thinking blocks must be passed back unmodified and in their original order; a modified block results in a 400 `invalid_request_error`.

              - `thinking: string`

                The `thinking` text of this block as returned by the API.

            - `RedactedThinkingBlockParam object`

              - `type: "redacted_thinking"`

              - `data: string`

                The `data` value of this redacted thinking block, exactly as returned by the API in a previous response. Opaque and encrypted; pass it back unchanged.

            - `ToolUseBlockParam object`

              - `type: "tool_use"`

              - `id: string`

                pattern: ^[a-zA-Z0-9_-]+$

              - `input: map[unknown]`

              - `name: string`

                minLength: 1, maxLength: 200

              - `cache_control: optional CacheControlEphemeral or null`

                Create a cache control breakpoint at this content block.

              - `caller: optional DirectCaller or ServerToolCaller or ServerToolCaller20260120`

                - `DirectCaller object`

                  Tool invocation directly from the model.

                  - `type: "direct"`

                - `ServerToolCaller object`

                  Tool invocation generated by a server-side tool.

                  - `type: "code_execution_20250825"`

                  - `tool_id: string`

                    pattern: ^srvtoolu_[a-zA-Z0-9_]+$

                - `ServerToolCaller20260120 object`

                  - `type: "code_execution_20260120"`

                  - `tool_id: string`

                    pattern: ^srvtoolu_[a-zA-Z0-9_]+$

              - `toolset_name: optional string or null`

                For a toolset member tool_use, the toolset family this member belongs to.

                minLength: 1, maxLength: 64, pattern: ^[a-zA-Z0-9_-]+$

            - `ToolResultBlockParam object`

              - `type: "tool_result"`

              - `tool_use_id: string`

                pattern: ^[a-zA-Z0-9_-]+$

              - `cache_control: optional CacheControlEphemeral or null`

                Create a cache control breakpoint at this content block.

              - `content: optional string or array of TextBlockParam or ImageBlockParam or SearchResultBlockParam or 3 more`

                - `string`

                - `array of TextBlockParam or ImageBlockParam or SearchResultBlockParam or 3 more`

                  - `TextBlockParam object`

                  - `ImageBlockParam object`

                  - `SearchResultBlockParam object`

                  - `DocumentBlockParam object`

                  - `ToolReferenceBlockParam object`

                    Tool reference block that can be included in tool_result content.

                    - `type: "tool_reference"`

                    - `tool_name: string`

                      minLength: 1, maxLength: 256, pattern: ^[a-zA-Z0-9_-]{1,256}$

                    - `cache_control: optional CacheControlEphemeral or null`

                      Create a cache control breakpoint at this content block.

                  - `BrowserStateBlockParam object`

                    The caller's browser state after a browser toolset member call —
                    the full inventory of open tabs, which tab is active, and any side
                    effects (tabs opened, download state changes) the call produced.

                    At most one per `tool_result`, only on a non-error result answering a
                    browser toolset member `tool_use`. The server renders the
                    model-visible text from it; the model never sees the raw fields.

                    - `type: "browser_state"`

                    - `tabs: array of BrowserStateTabEntry`

                      All tabs open in the browser after this call — the full inventory, not a delta. May be empty. Whenever non-empty, exactly one entry carries `active: true`.

                      maxItems: 100

                      - `tab_id: string`

                        The caller-assigned identifier for this tab, unique within the inventory.

                        minLength: 1, maxLength: 4096, pattern: ^[^\x00-\x1f\x7f-\x9f\u2028\u2029]*$

                      - `title: string`

                        The title of the page the tab is showing. May be empty.

                        maxLength: 4096, pattern: ^[^\x00-\x1f\x7f-\x9f\u2028\u2029]*$

                      - `url: string`

                        The URL of the page the tab is showing. May be empty.

                        maxLength: 4096, pattern: ^[^\x00-\x1f\x7f-\x9f\u2028\u2029]*$

                      - `active: optional boolean`

                        Whether this tab is the active tab after this call. Whenever `tabs` is non-empty, exactly one entry is marked `active: true`.

                    - `cache_control: optional CacheControlEphemeral or null`

                      Create a cache control breakpoint at this content block.

                    - `state_changes: optional array of BrowserStateChange or null`

                      Tabs opened and download state changes during this call. "Nothing to report" is expressed by omitting the field, never by an empty list.

                      minItems: 1, maxItems: 200

                      - `BrowserStateChangeTabOpened object`

                        A tab this call's execution opened that remains open at its end —
                        the creation delta of the `tabs` inventory, not an event log.

                        Carries only the `tab_id`; the tab's `title` and `url` live on its
                        `tabs` entry, which must include the same `tab_id`. A tab opened
                        during a failed call gets no deferred `tab_opened`; it simply appears
                        in the next result's `tabs` inventory.

                        - `type: "tab_opened"`

                        - `tab_id: string`

                          The `tab_id` of the opened tab, present in `tabs`.

                          minLength: 1, maxLength: 4096, pattern: ^[^\x00-\x1f\x7f-\x9f\u2028\u2029]*$

                      - `BrowserStateChangeDownloadStarted object`

                        A file download that started during this call.

                        - `type: "download_started"`

                        - `download_id: string`

                          The caller-assigned identifier for this download, stable across the state changes reporting it.

                          minLength: 1, maxLength: 4096, pattern: ^[^\x00-\x1f\x7f-\x9f\u2028\u2029]*$

                        - `url: string`

                          The final post-redirect URL the download was served from.

                          maxLength: 4096, pattern: ^[^\x00-\x1f\x7f-\x9f\u2028\u2029]*$

                      - `BrowserStateChangeDownloadCompleted object`

                        A file download that finished during this call, reported with the
                        same `download_id` as its `download_started` — or without a prior
                        `download_started`, when the download finished during the call that
                        started it (at most one state change per `download_id` per result).

                        - `type: "download_completed"`

                        - `download_id: string`

                          The caller-assigned identifier for this download, stable across the state changes reporting it.

                          minLength: 1, maxLength: 4096, pattern: ^[^\x00-\x1f\x7f-\x9f\u2028\u2029]*$

                        - `url: string`

                          The final post-redirect URL the download was served from.

                          maxLength: 4096, pattern: ^[^\x00-\x1f\x7f-\x9f\u2028\u2029]*$

                        - `path: optional string or null`

                          Where the executor saved the file, on the executor's filesystem. Only included when another tool in the same environment can read the file at that path.

                          maxLength: 4096, pattern: ^[^\x00-\x1f\x7f-\x9f\u2028\u2029]*$

                        - `size_bytes: optional number or null`

                          The completed download's size.

                          minimum: 0

                      - `BrowserStateChangeDownloadFailed object`

                        A file download that failed — or was cancelled — during this call.

                        - `type: "download_failed"`

                        - `download_id: string`

                          The caller-assigned identifier for this download, stable across the state changes reporting it.

                          minLength: 1, maxLength: 4096, pattern: ^[^\x00-\x1f\x7f-\x9f\u2028\u2029]*$

                        - `url: string`

                          The final post-redirect URL the download was served from.

                          maxLength: 4096, pattern: ^[^\x00-\x1f\x7f-\x9f\u2028\u2029]*$

                        - `error: optional string or null`

                          The failure or cancellation detail, when known.

                          maxLength: 4096, pattern: ^[^\x00-\x1f\x7f-\x9f\u2028\u2029]*$

              - `is_error: optional boolean`

              - `status: optional "running" or "completed" or "failed"`

                The state of the tool call after this result. `running` keeps the call open, so that later `user` messages can send more results for it. `running` works only for a call to a custom tool that the request defines, and only when the model made that call directly, not from code execution. The request must then declare the `wait_20261101` tool. `completed` and `failed` end the call, and `failed` means the same as `is_error: true`. `status` and `is_error` cannot be sent together. Without `status`, the call ends as `failed` if `is_error` is true, and as `completed` otherwise.

                - `"running"`

                - `"completed"`

                - `"failed"`

              - `toolset_name: optional string or null`

                For a toolset member tool_result, the toolset family of the paired tool_use.

                minLength: 1, maxLength: 64, pattern: ^[a-zA-Z0-9_-]+$

            - `ServerToolUseBlockParam object`

              - `type: "server_tool_use"`

              - `id: string`

                pattern: ^srvtoolu_[a-zA-Z0-9_]+$

              - `input: map[unknown]`

              - `name: "web_search" or "web_fetch" or "code_execution" or 4 more`

                - `"web_search"`

                - `"web_fetch"`

                - `"code_execution"`

                - `"bash_code_execution"`

                - `"text_editor_code_execution"`

                - `"tool_search_tool_regex"`

                - `"tool_search_tool_bm25"`

              - `cache_control: optional CacheControlEphemeral or null`

                Create a cache control breakpoint at this content block.

              - `caller: optional DirectCaller or ServerToolCaller or ServerToolCaller20260120`

                - `DirectCaller object`

                  Tool invocation directly from the model.

                - `ServerToolCaller object`

                  Tool invocation generated by a server-side tool.

                - `ServerToolCaller20260120 object`

            - `WebSearchToolResultBlockParam object`

              - `type: "web_search_tool_result"`

              - `content: WebSearchToolResultBlockParamContent`

                - `WebSearchToolResultBlockItem = array of WebSearchResultBlockParam`

                  - `type: "web_search_result"`

                  - `encrypted_content: string`

                  - `title: string`

                  - `url: string`

                  - `page_age: optional string or null`

                - `WebSearchToolRequestErrorObject object`

                  - `type: "web_search_tool_result_error"`

                  - `error_code: WebSearchToolResultErrorCode`

                    - `"invalid_tool_input"`

                    - `"unavailable"`

                    - `"max_uses_exceeded"`

                    - `"too_many_requests"`

                    - `"query_too_long"`

                    - `"request_too_large"`

              - `tool_use_id: string`

                pattern: ^srvtoolu_[a-zA-Z0-9_]+$

              - `cache_control: optional CacheControlEphemeral or null`

                Create a cache control breakpoint at this content block.

              - `caller: optional DirectCaller or ServerToolCaller or ServerToolCaller20260120`

                - `DirectCaller object`

                  Tool invocation directly from the model.

                - `ServerToolCaller object`

                  Tool invocation generated by a server-side tool.

                - `ServerToolCaller20260120 object`

            - `WebFetchToolResultBlockParam object`

              - `type: "web_fetch_tool_result"`

              - `content: WebFetchToolResultErrorBlockParam or WebFetchBlockParam`

                - `WebFetchToolResultErrorBlockParam object`

                  - `type: "web_fetch_tool_result_error"`

                  - `error_code: WebFetchToolResultErrorCode`

                    - `"invalid_tool_input"`

                    - `"url_too_long"`

                    - `"url_not_allowed"`

                    - `"url_not_in_prior_context"`

                    - `"url_not_accessible"`

                    - `"unsupported_content_type"`

                    - `"too_many_requests"`

                    - `"max_uses_exceeded"`

                    - `"unavailable"`

                    - `"content_too_large"`

                - `WebFetchBlockParam object`

                  - `type: "web_fetch_result"`

                  - `content: DocumentBlockParam`

                  - `url: string`

                    Fetched content URL

                  - `retrieved_at: optional string or null`

                    ISO 8601 timestamp when the content was retrieved

              - `tool_use_id: string`

                pattern: ^srvtoolu_[a-zA-Z0-9_]+$

              - `cache_control: optional CacheControlEphemeral or null`

                Create a cache control breakpoint at this content block.

              - `caller: optional DirectCaller or ServerToolCaller or ServerToolCaller20260120`

                - `DirectCaller object`

                  Tool invocation directly from the model.

                - `ServerToolCaller object`

                  Tool invocation generated by a server-side tool.

                - `ServerToolCaller20260120 object`

            - `CodeExecutionToolResultBlockParam object`

              - `type: "code_execution_tool_result"`

              - `content: CodeExecutionToolResultBlockParamContent`

                - `CodeExecutionToolResultErrorParam object`

                  - `type: "code_execution_tool_result_error"`

                  - `error_code: CodeExecutionToolResultErrorCode`

                    - `"invalid_tool_input"`

                    - `"unavailable"`

                    - `"too_many_requests"`

                    - `"execution_time_exceeded"`

                - `CodeExecutionResultBlockParam object`

                  - `type: "code_execution_result"`

                  - `content: array of CodeExecutionOutputBlockParam`

                    - `type: "code_execution_output"`

                    - `file_id: string`

                  - `return_code: number`

                  - `stderr: string`

                  - `stdout: string`

                - `EncryptedCodeExecutionResultBlockParam object`

                  The output and exit code of Python code that Claude ran with the code execution tool, with standard output in encrypted form, sent back in a later request.

                  - `type: "encrypted_code_execution_result"`

                  - `content: array of CodeExecutionOutputBlockParam`

                    - `type: "code_execution_output"`

                    - `file_id: string`

                  - `encrypted_stdout: string`

                  - `return_code: number`

                  - `stderr: string`

              - `tool_use_id: string`

                pattern: ^srvtoolu_[a-zA-Z0-9_]+$

              - `cache_control: optional CacheControlEphemeral or null`

                Create a cache control breakpoint at this content block.

            - `BashCodeExecutionToolResultBlockParam object`

              - `type: "bash_code_execution_tool_result"`

              - `content: BashCodeExecutionToolResultErrorParam or BashCodeExecutionResultBlockParam`

                - `BashCodeExecutionToolResultErrorParam object`

                  - `type: "bash_code_execution_tool_result_error"`

                  - `error_code: BashCodeExecutionToolResultErrorCode`

                    - `"invalid_tool_input"`

                    - `"unavailable"`

                    - `"too_many_requests"`

                    - `"execution_time_exceeded"`

                    - `"output_file_too_large"`

                - `BashCodeExecutionResultBlockParam object`

                  - `type: "bash_code_execution_result"`

                  - `content: array of BashCodeExecutionOutputBlockParam`

                    - `type: "bash_code_execution_output"`

                    - `file_id: string`

                  - `return_code: number`

                  - `stderr: string`

                  - `stdout: string`

              - `tool_use_id: string`

                pattern: ^srvtoolu_[a-zA-Z0-9_]+$

              - `cache_control: optional CacheControlEphemeral or null`

                Create a cache control breakpoint at this content block.

            - `TextEditorCodeExecutionToolResultBlockParam object`

              - `type: "text_editor_code_execution_tool_result"`

              - `content: TextEditorCodeExecutionToolResultErrorParam or TextEditorCodeExecutionViewResultBlockParam or TextEditorCodeExecutionCreateResultBlockParam or TextEditorCodeExecutionStrReplaceResultBlockParam`

                - `TextEditorCodeExecutionToolResultErrorParam object`

                  - `type: "text_editor_code_execution_tool_result_error"`

                  - `error_code: TextEditorCodeExecutionToolResultErrorCode`

                    - `"invalid_tool_input"`

                    - `"unavailable"`

                    - `"too_many_requests"`

                    - `"execution_time_exceeded"`

                    - `"file_not_found"`

                  - `error_message: optional string or null`

                - `TextEditorCodeExecutionViewResultBlockParam object`

                  - `type: "text_editor_code_execution_view_result"`

                  - `content: string`

                  - `file_type: "text" or "image" or "pdf"`

                    - `"text"`

                    - `"image"`

                    - `"pdf"`

                  - `num_lines: optional number or null`

                  - `start_line: optional number or null`

                  - `total_lines: optional number or null`

                - `TextEditorCodeExecutionCreateResultBlockParam object`

                  - `type: "text_editor_code_execution_create_result"`

                  - `is_file_update: boolean`

                - `TextEditorCodeExecutionStrReplaceResultBlockParam object`

                  - `type: "text_editor_code_execution_str_replace_result"`

                  - `lines: optional array of string or null`

                  - `new_lines: optional number or null`

                  - `new_start: optional number or null`

                  - `old_lines: optional number or null`

                  - `old_start: optional number or null`

              - `tool_use_id: string`

                pattern: ^srvtoolu_[a-zA-Z0-9_]+$

              - `cache_control: optional CacheControlEphemeral or null`

                Create a cache control breakpoint at this content block.

            - `ToolSearchToolResultBlockParam object`

              - `type: "tool_search_tool_result"`

              - `content: ToolSearchToolResultErrorParam or ToolSearchToolSearchResultBlockParam`

                - `ToolSearchToolResultErrorParam object`

                  - `type: "tool_search_tool_result_error"`

                  - `error_code: ToolSearchToolResultErrorCode`

                    - `"invalid_tool_input"`

                    - `"unavailable"`

                    - `"too_many_requests"`

                    - `"execution_time_exceeded"`

                  - `error_message: optional string or null`

                - `ToolSearchToolSearchResultBlockParam object`

                  - `type: "tool_search_tool_search_result"`

                  - `tool_references: array of ToolReferenceBlockParam`

                    - `type: "tool_reference"`

                    - `tool_name: string`

                      minLength: 1, maxLength: 256, pattern: ^[a-zA-Z0-9_-]{1,256}$

                    - `cache_control: optional CacheControlEphemeral or null`

                      Create a cache control breakpoint at this content block.

              - `tool_use_id: string`

                pattern: ^srvtoolu_[a-zA-Z0-9_]+$

              - `cache_control: optional CacheControlEphemeral or null`

                Create a cache control breakpoint at this content block.

            - `ContainerUploadBlockParam object`

              A content block that represents a file to be uploaded to the container
              Files uploaded via this block will be available in the container's input directory.

              - `type: "container_upload"`

              - `file_id: string`

              - `cache_control: optional CacheControlEphemeral or null`

                Create a cache control breakpoint at this content block.

        - `role: "user"`

      - `AssistantMessageParam object`

        - `content: MessageContentParam`

        - `role: "assistant"`

      - `SystemMessageParam object`

        - `content: string or array of TextBlockParam`

          - `string`

          - `Blocks = array of TextBlockParam`

            - `type: "text"`

            - `text: string`

              minLength: 1

            - `cache_control: optional CacheControlEphemeral or null`

              Create a cache control breakpoint at this content block.

            - `citations: optional array of TextCitationParam or null`

        - `role: "system"`

    - `model: Model`

      The model that will complete your prompt.

      See [models](https://docs.anthropic.com/en/docs/models-overview) for additional details and options.

      - `"claude-opus-5-6"`

        Powerful intelligence for coding, knowledge work, and long-running agents

      - `"claude-sonnet-5-6"`

        Efficient model for coding and agents

      - `"claude-fable-5-2"`

        Built for the most ambitious work in coding, enterprise workflows, and the sciences

      - `"claude-mythos-5-2"`

        Built for the most demanding cybersecurity and life sciences research, available through verification programs

      - `"claude-haiku-5-5"`

        Fastest model for high-volume, real-time tasks

      - `"claude-sonnet-5-5"`

        Efficient model for coding and agents

      - `"claude-fable-5-1"`

        Frontier intelligence for ambitious tasks across coding, scientific discovery, and enterprise workflows

      - `"claude-opus-5-5"`

        Powerful intelligence for coding, knowledge work, and long-running agents

      - `"claude-mythos-5-1"`

        Our most capable model for cybersecurity and biology research, available through trusted access programs

      - `"claude-sonnet-5"`

        Efficient model for coding and agents

      - `"claude-fable-5"`

        Next generation of intelligence for the hardest knowledge work and coding problems

      - `"claude-mythos-5"`

        Most capable model for cybersecurity and biology research

      - `"claude-opus-5"`

        Powerful intelligence for long-running agents and coding

      - `"claude-opus-4-8"`

        Powerful intelligence for long-running agents and coding

      - `"claude-opus-4-7"`

        Powerful intelligence for long-running agents and coding

      - `"claude-opus-4-6"`

        Powerful intelligence for long-running agents and coding

      - `"claude-sonnet-4-6"`

        Best combination of speed and intelligence

      - `"claude-haiku-4-5"`

      - `"claude-haiku-4-5-20251001"`

      - `"claude-opus-4-5"`

        **Deprecated**: Will reach end-of-life on January 22, 2027. Please migrate to claude-opus-5-5. Visit https://docs.anthropic.com/en/docs/resources/model-deprecations for more information.

        Powerful intelligence for long-running agents and coding

      - `"claude-opus-4-5-20251101"`

        **Deprecated**: Will reach end-of-life on January 22, 2027. Please migrate to claude-opus-5-5. Visit https://docs.anthropic.com/en/docs/resources/model-deprecations for more information.

        Powerful intelligence for long-running agents and coding

      - `string`

    - `cache_control: optional CacheControlEphemeral or null`

      Top-level cache control automatically applies a cache_control marker to the last cacheable block in the request.

    - `container: optional MessageCreateParamsContainer or null`

      Container identifier for reuse across requests.

      - `ContainerParams object`

        Container parameters with skills to be loaded.

        - `id: optional string or null`

          Container id

        - `skills: optional array of SkillParams or null`

          List of skills to load in the container

          maxItems: 20

          - `type: "anthropic" or "custom"`

            Type of skill - either 'anthropic' (built-in) or 'custom' (user-defined)

            - `"anthropic"`

            - `"custom"`

          - `skill_id: string`

            Skill ID

            minLength: 1, maxLength: 64

          - `version: optional string`

            Skill version or 'latest' for most recent version

            minLength: 1, maxLength: 64

      - `string`

    - `diagnostics: optional DiagnosticsParam or null`

      Request-level diagnostics. Supply `previous_message_id` to have the response include `diagnostics.cache_miss_reason` explaining any prompt-cache divergence from that prior request.

      - `previous_message_id: optional string or null`

        The `id` (`msg_...`) from this client's previous /v1/messages response. The server compares that request's prompt fingerprint against this one and returns `diagnostics.cache_miss_reason` when the prompt-cache prefix could not be reused. Pass `null` on the first turn to opt in without a prior message to compare.

        maxLength: 256

    - `inference_geo: optional string or null`

      Specifies the geographic region for inference processing. If not specified, the workspace's `default_inference_geo` is used.

    - `metadata: optional Metadata`

      An object describing metadata about the request.

      - `user_id: optional string or null`

        An external identifier for the user who is associated with the request.

        This should be a uuid, hash value, or other opaque identifier. Anthropic may use this id to help detect abuse. Do not include any identifying information such as name, email address, or phone number.

        maxLength: 512

    - `output_config: optional OutputConfig`

      Configuration options for the model's output, such as the output format.

      - `effort: optional "low" or "medium" or "high" or 2 more or null`

        How much effort the model should put into its response. Higher effort levels may result in more thorough analysis but take longer.

        Valid values are `low`, `medium`, `high`, `xhigh`, or `max`.

        - `"low"`

        - `"medium"`

        - `"high"`

        - `"xhigh"`

        - `"max"`

      - `format: optional JSONOutputFormat or null`

        A schema to specify Claude's output format in responses. See [structured outputs](https://platform.claude.com/docs/en/build-with-claude/structured-outputs?sdk=http)

        - `type: "json_schema"`

        - `schema: map[unknown]`

          The JSON schema of the format

    - `service_tier: optional "auto" or "standard_only"`

      Determines whether to use priority capacity (if available) or standard capacity for this request.

      Anthropic offers different levels of service for your API requests. See [service-tiers](https://platform.claude.com/docs/en/api/service-tiers?sdk=http) for details.

      - `"auto"`

      - `"standard_only"`

    - `speed: optional "standard" or "fast" or null`

      The inference speed mode for this request. `"fast"` enables high output-tokens-per-second inference.

      Some models require the `fast-mode-2026-02-01` beta header when `speed` is `"fast"`. See [fast mode](https://platform.claude.com/docs/en/build-with-claude/fast-mode?sdk=http) for which models.

      - `"standard"`

      - `"fast"`

    - `stop_sequences: optional array of string`

      Custom text sequences that will cause the model to stop generating.

      Our models will normally stop when they have naturally completed their turn, which will result in a response `stop_reason` of `"end_turn"`.

      If you want the model to stop generating when it encounters custom strings of text, you can use the `stop_sequences` parameter. If the model encounters one of the custom sequences, the response `stop_reason` value will be `"stop_sequence"` and the response `stop_sequence` value will contain the matched stop sequence.

    - `stream: optional boolean`

      Whether to incrementally stream the response using server-sent events. When `true`, SDKs return a raw event stream.

      In the TypeScript, Python and Ruby SDKs, the recommended way to stream is `messages.stream()`. It sets `stream` for you and accumulates the events into the final message. See [Streaming with SDKs](https://platform.claude.com/docs/en/build-with-claude/streaming?sdk=http#streaming-with-sdks) for an example in each language.

    - `system: optional string or array of TextBlockParam`

      System prompt.

      A system prompt is a way of providing context and instructions to Claude, such as specifying a particular goal or role. See our [guide to system prompts](https://platform.claude.com/docs/en/build-with-claude/prompt-engineering/claude-prompting-best-practices?sdk=http#give-claude-a-role).

      - `string`

      - `array of TextBlockParam`

        - `type: "text"`

        - `text: string`

          minLength: 1

        - `cache_control: optional CacheControlEphemeral or null`

          Create a cache control breakpoint at this content block.

        - `citations: optional array of TextCitationParam or null`

    - `thinking: optional ThinkingConfigParam`

      Configuration for Claude's thinking.

      With `{"type": "adaptive"}`, Claude decides when and how much to think. With `{"type": "enabled"}` (manual extended thinking), you set a `budget_tokens` of at least 1,024. Thinking tokens count toward your `max_tokens` limit.

      Which `type` values are accepted, and what happens when you omit `thinking`, depend on the model. See [thinking](https://platform.claude.com/docs/en/build-with-claude/thinking?sdk=http#configuring-thinking) for each model's behavior.

      - `ThinkingConfigEnabled object`

        - `type: "enabled"`

        - `budget_tokens: number`

          Determines how many tokens Claude can use for its internal reasoning process. Larger budgets can enable more thorough analysis for complex problems, improving response quality.

          Must be ≥1024 and less than `max_tokens`.

          See [extended thinking](https://platform.claude.com/docs/en/build-with-claude/extended-thinking?sdk=http) for details.

          minimum: 1024

        - `display: optional "summarized" or "omitted" or null`

          Controls how thinking content appears in the response. When set to `summarized`, thinking is returned normally. When set to `omitted`, thinking content is redacted but a signature is returned for multi-turn continuity. The default depends on the model; see [Controlling thinking display](https://platform.claude.com/docs/en/build-with-claude/thinking?sdk=http#controlling-thinking-display).

          - `"summarized"`

          - `"omitted"`

      - `ThinkingConfigDisabled object`

        - `type: "disabled"`

      - `ThinkingConfigBetweenTools object`

        - `type: "between_tools"`

      - `ThinkingConfigAdaptive object`

        - `type: "adaptive"`

        - `display: optional "summarized" or "omitted" or null`

          Controls how thinking content appears in the response. When set to `summarized`, thinking is returned normally. When set to `omitted`, thinking content is redacted but a signature is returned for multi-turn continuity. The default depends on the model; see [Controlling thinking display](https://platform.claude.com/docs/en/build-with-claude/thinking?sdk=http#controlling-thinking-display).

          - `"summarized"`

          - `"omitted"`

    - `tool_choice: optional ToolChoice`

      How the model should use the provided tools. The model can use a specific tool, any available tool, decide by itself, or not use tools at all.

      - `ToolChoiceAuto object`

        The model will automatically decide whether to use tools.

        - `type: "auto"`

        - `disable_parallel_tool_use: optional boolean`

          Whether to disable parallel tool use.

          Defaults to `false`. If set to `true`, the model will output at most one tool use.

      - `ToolChoiceAny object`

        The model will use any available tools.

        - `type: "any"`

        - `disable_parallel_tool_use: optional boolean`

          Whether to disable parallel tool use.

          Defaults to `false`. If set to `true`, the model will output exactly one tool use.

      - `ToolChoiceTool object`

        The model will use the specified tool with `tool_choice.name`.

        - `type: "tool"`

        - `name: string`

          The name of the tool to use.

        - `disable_parallel_tool_use: optional boolean`

          Whether to disable parallel tool use.

          Defaults to `false`. If set to `true`, the model will output exactly one tool use.

      - `ToolChoiceNone object`

        The model will not be allowed to use tools.

        - `type: "none"`

    - `tools: optional array of ToolUnion`

      Definitions of tools that the model may use.

      If you include `tools` in your API request, the model may return `tool_use` content blocks that represent the model's use of those tools. You can then run those tools using the tool input generated by the model and then optionally return results back to the model using `tool_result` content blocks.

      There are two types of tools: **client tools** and **server tools**. The behavior described below applies to client tools. For [server tools](https://platform.claude.com/docs/en/agents-and-tools/tool-use/server-tools?sdk=http), see their individual documentation as each has its own behavior (e.g., the [web search tool](https://platform.claude.com/docs/en/agents-and-tools/tool-use/web-search-tool?sdk=http)).

      Each tool definition includes:

      * `name`: Name of the tool.
      * `description`: Optional, but strongly-recommended description of the tool.
      * `input_schema`: [JSON schema](https://json-schema.org/draft/2020-12) for the tool `input` shape that the model will produce in `tool_use` output content blocks.

      For example, if you defined `tools` as:

      ```json
      [
        {
          "name": "get_stock_price",
          "description": "Get the current stock price for a given ticker symbol.",
          "input_schema": {
            "type": "object",
            "properties": {
              "ticker": {
                "type": "string",
                "description": "The stock ticker symbol, e.g. AAPL for Apple Inc."
              }
            },
            "required": ["ticker"]
          }
        }
      ]
      ```

      And then asked the model "What's the S&P 500 at today?", the model might produce `tool_use` content blocks in the response like this:

      ```json
      [
        {
          "type": "tool_use",
          "id": "toolu_01D7FLrfh4GYq7yT1ULFeyMV",
          "name": "get_stock_price",
          "input": { "ticker": "^GSPC" }
        }
      ]
      ```

      You might then run your `get_stock_price` tool with `{"ticker": "^GSPC"}` as an input, and return the following back to the model in a subsequent `user` message:

      ```json
      [
        {
          "type": "tool_result",
          "tool_use_id": "toolu_01D7FLrfh4GYq7yT1ULFeyMV",
          "content": "259.75 USD"
        }
      ]
      ```

      Tools can be used for workflows that include running client-side tools and functions, or more generally whenever you want the model to produce a particular JSON structure of output.

      See our [guide](https://platform.claude.com/docs/en/agents-and-tools/tool-use/overview?sdk=http) for more details.

      - `Tool object`

        - `type: optional "custom" or null`

        - `input_schema: object`

          [JSON schema](https://json-schema.org/draft/2020-12) for this tool's input.

          This defines the shape of the `input` that your tool accepts and that the model will produce.

          - `type: "object"`

          - `properties: optional map[unknown] or null`

          - `required: optional array of string or null`

        - `name: string`

          Name of the tool.

          This is how the tool will be called by the model and in `tool_use` blocks.

          minLength: 1, maxLength: 128, pattern: ^[a-zA-Z0-9_-]{1,128}$

        - `allowed_callers: optional array of "direct" or "code_execution_20250825" or "code_execution_20260120" or "code_execution_20260521"`

          - `"direct"`

          - `"code_execution_20250825"`

          - `"code_execution_20260120"`

          - `"code_execution_20260521"`

        - `cache_control: optional CacheControlEphemeral or null`

          Create a cache control breakpoint at this content block.

        - `defer_loading: optional boolean`

          If true, tool will not be included in initial system prompt. Only loaded when returned via tool_reference from tool search.

        - `description: optional string`

          Description of what this tool does.

          Tool descriptions should be as detailed as possible. The more information that the model has about what the tool is and how to use it, the better it will perform. You can use natural language descriptions to reinforce important aspects of the tool input JSON schema.

        - `eager_input_streaming: optional boolean or null`

          Enable eager input streaming for this tool. When true, tool input parameters will be streamed incrementally as they are generated, and types will be inferred on-the-fly rather than buffering the full JSON output. When false, streaming is disabled for this tool even if the fine-grained-tool-streaming beta is active. When null (default), uses the default behavior based on beta headers.

        - `input_examples: optional array of map[unknown]`

        - `strict: optional boolean`

          When true, guarantees schema validation on tool names and inputs

      - `ToolBash20250124 object`

        - `type: "bash_20250124"`

        - `name: "bash"`

          Name of the tool.

          This is how the tool will be called by the model and in `tool_use` blocks.

        - `allowed_callers: optional array of "direct" or "code_execution_20250825" or "code_execution_20260120" or "code_execution_20260521"`

          - `"direct"`

          - `"code_execution_20250825"`

          - `"code_execution_20260120"`

          - `"code_execution_20260521"`

        - `cache_control: optional CacheControlEphemeral or null`

          Create a cache control breakpoint at this content block.

        - `defer_loading: optional boolean`

          If true, tool will not be included in initial system prompt. Only loaded when returned via tool_reference from tool search.

        - `input_examples: optional array of map[unknown]`

        - `strict: optional boolean`

          When true, guarantees schema validation on tool names and inputs

      - `CodeExecutionTool20250522 object`

        - `type: "code_execution_20250522"`

        - `name: "code_execution"`

          Name of the tool.

          This is how the tool will be called by the model and in `tool_use` blocks.

        - `allowed_callers: optional array of "direct" or "code_execution_20250825" or "code_execution_20260120" or "code_execution_20260521"`

          - `"direct"`

          - `"code_execution_20250825"`

          - `"code_execution_20260120"`

          - `"code_execution_20260521"`

        - `cache_control: optional CacheControlEphemeral or null`

          Create a cache control breakpoint at this content block.

        - `defer_loading: optional boolean`

          If true, tool will not be included in initial system prompt. Only loaded when returned via tool_reference from tool search.

        - `strict: optional boolean`

          When true, guarantees schema validation on tool names and inputs

      - `CodeExecutionTool20250825 object`

        - `type: "code_execution_20250825"`

        - `name: "code_execution"`

          Name of the tool.

          This is how the tool will be called by the model and in `tool_use` blocks.

        - `allowed_callers: optional array of "direct" or "code_execution_20250825" or "code_execution_20260120" or "code_execution_20260521"`

          - `"direct"`

          - `"code_execution_20250825"`

          - `"code_execution_20260120"`

          - `"code_execution_20260521"`

        - `cache_control: optional CacheControlEphemeral or null`

          Create a cache control breakpoint at this content block.

        - `defer_loading: optional boolean`

          If true, tool will not be included in initial system prompt. Only loaded when returned via tool_reference from tool search.

        - `strict: optional boolean`

          When true, guarantees schema validation on tool names and inputs

      - `CodeExecutionTool20260120 object`

        A `tools` entry for the code execution tool, version `code_execution_20260120`. It adds REPL state persistence to version `code_execution_20250825`.

        REPL state persistence applies with programmatic tool calling. With it, the Python interpreter state, such as variable bindings, persists across requests that reuse the container.

        See the [code execution tool guide](https://platform.claude.com/docs/en/agents-and-tools/tool-use/code-execution-tool?sdk=http#tool-versions) to learn what each tool version adds.

        - `type: "code_execution_20260120"`

        - `name: "code_execution"`

          Name of the tool.

          This is how the tool will be called by the model and in `tool_use` blocks.

        - `allowed_callers: optional array of "direct" or "code_execution_20250825" or "code_execution_20260120" or "code_execution_20260521"`

          - `"direct"`

          - `"code_execution_20250825"`

          - `"code_execution_20260120"`

          - `"code_execution_20260521"`

        - `cache_control: optional CacheControlEphemeral or null`

          Create a cache control breakpoint at this content block.

        - `defer_loading: optional boolean`

          If true, tool will not be included in initial system prompt. Only loaded when returned via tool_reference from tool search.

        - `strict: optional boolean`

          When true, guarantees schema validation on tool names and inputs

      - `CodeExecutionTool20260521 object`

        Code execution tool with REPL state persistence.

        - `type: "code_execution_20260521"`

        - `name: "code_execution"`

          Name of the tool.

          This is how the tool will be called by the model and in `tool_use` blocks.

        - `allowed_callers: optional array of "direct" or "code_execution_20250825" or "code_execution_20260120" or "code_execution_20260521"`

          - `"direct"`

          - `"code_execution_20250825"`

          - `"code_execution_20260120"`

          - `"code_execution_20260521"`

        - `cache_control: optional CacheControlEphemeral or null`

          Create a cache control breakpoint at this content block.

        - `defer_loading: optional boolean`

          If true, tool will not be included in initial system prompt. Only loaded when returned via tool_reference from tool search.

        - `strict: optional boolean`

          When true, guarantees schema validation on tool names and inputs

      - `BrowserToolset20260801 object`

        The browser toolset: a single `tools[]` entry (carrying no
        `name`) that declares the browser tool family. The model is served
        the family's tool with any members disabled via `configs` removed
        from its schema.

        - `type: "browser_toolset_20260801"`

        - `cache_control: optional CacheControlEphemeral or null`

          Create a cache control breakpoint at this content block.

        - `configs: optional BrowserToolsetConfigs or null`

          Sparse per-member overrides, keyed by member name. Absent, null, and {} are equivalent; a member's defaults apply wherever its key is absent.

          - `type: optional BrowserTypeConfig or null`

            `type`'s config overrides.

            - `defer_loading: optional boolean or null`

              Defer loading for this member. Must resolve to the same value on every enabled member of the toolset.

            - `enabled: optional boolean or null`

              Whether this member is offered to the model. Default is per member, per the toolset's documentation. A member whose enabled resolves false is withheld from the served schema.

          - `close_tab: optional BrowserCloseTabConfig or null`

            `close_tab`'s config overrides.

            - `defer_loading: optional boolean or null`

              Defer loading for this member. Must resolve to the same value on every enabled member of the toolset.

            - `enabled: optional boolean or null`

              Whether this member is offered to the model. Default is per member, per the toolset's documentation. A member whose enabled resolves false is withheld from the served schema.

          - `double_click: optional BrowserDoubleClickConfig or null`

            `double_click`'s config overrides.

            - `defer_loading: optional boolean or null`

              Defer loading for this member. Must resolve to the same value on every enabled member of the toolset.

            - `enabled: optional boolean or null`

              Whether this member is offered to the model. Default is per member, per the toolset's documentation. A member whose enabled resolves false is withheld from the served schema.

          - `file_upload: optional BrowserFileUploadConfig or null`

            `file_upload`'s config overrides.

            - `defer_loading: optional boolean or null`

              Defer loading for this member. Must resolve to the same value on every enabled member of the toolset.

            - `enabled: optional boolean or null`

              Whether this member is offered to the model. Default is per member, per the toolset's documentation. A member whose enabled resolves false is withheld from the served schema.

          - `find: optional BrowserFindConfig or null`

            `find`'s config overrides.

            - `defer_loading: optional boolean or null`

              Defer loading for this member. Must resolve to the same value on every enabled member of the toolset.

            - `enabled: optional boolean or null`

              Whether this member is offered to the model. Default is per member, per the toolset's documentation. A member whose enabled resolves false is withheld from the served schema.

          - `form_input: optional BrowserFormInputConfig or null`

            `form_input`'s config overrides.

            - `defer_loading: optional boolean or null`

              Defer loading for this member. Must resolve to the same value on every enabled member of the toolset.

            - `enabled: optional boolean or null`

              Whether this member is offered to the model. Default is per member, per the toolset's documentation. A member whose enabled resolves false is withheld from the served schema.

          - `get_page_text: optional BrowserGetPageTextConfig or null`

            `get_page_text`'s config overrides.

            - `defer_loading: optional boolean or null`

              Defer loading for this member. Must resolve to the same value on every enabled member of the toolset.

            - `enabled: optional boolean or null`

              Whether this member is offered to the model. Default is per member, per the toolset's documentation. A member whose enabled resolves false is withheld from the served schema.

          - `hold_key: optional BrowserHoldKeyConfig or null`

            `hold_key`'s config overrides.

            - `defer_loading: optional boolean or null`

              Defer loading for this member. Must resolve to the same value on every enabled member of the toolset.

            - `enabled: optional boolean or null`

              Whether this member is offered to the model. Default is per member, per the toolset's documentation. A member whose enabled resolves false is withheld from the served schema.

          - `hover: optional BrowserHoverConfig or null`

            `hover`'s config overrides.

            - `defer_loading: optional boolean or null`

              Defer loading for this member. Must resolve to the same value on every enabled member of the toolset.

            - `enabled: optional boolean or null`

              Whether this member is offered to the model. Default is per member, per the toolset's documentation. A member whose enabled resolves false is withheld from the served schema.

          - `javascript_exec: optional BrowserJavaScriptExecConfig or null`

            `javascript_exec`'s config overrides.

            - `defer_loading: optional boolean or null`

              Defer loading for this member. Must resolve to the same value on every enabled member of the toolset.

            - `enabled: optional boolean or null`

              Whether this member is offered to the model. Default is per member, per the toolset's documentation. A member whose enabled resolves false is withheld from the served schema.

          - `key: optional BrowserKeyConfig or null`

            `key`'s config overrides.

            - `defer_loading: optional boolean or null`

              Defer loading for this member. Must resolve to the same value on every enabled member of the toolset.

            - `enabled: optional boolean or null`

              Whether this member is offered to the model. Default is per member, per the toolset's documentation. A member whose enabled resolves false is withheld from the served schema.

          - `left_click: optional BrowserLeftClickConfig or null`

            `left_click`'s config overrides.

            - `defer_loading: optional boolean or null`

              Defer loading for this member. Must resolve to the same value on every enabled member of the toolset.

            - `enabled: optional boolean or null`

              Whether this member is offered to the model. Default is per member, per the toolset's documentation. A member whose enabled resolves false is withheld from the served schema.

          - `left_click_drag: optional BrowserLeftClickDragConfig or null`

            `left_click_drag`'s config overrides.

            - `defer_loading: optional boolean or null`

              Defer loading for this member. Must resolve to the same value on every enabled member of the toolset.

            - `enabled: optional boolean or null`

              Whether this member is offered to the model. Default is per member, per the toolset's documentation. A member whose enabled resolves false is withheld from the served schema.

          - `left_mouse_down: optional BrowserLeftMouseDownConfig or null`

            `left_mouse_down`'s config overrides.

            - `defer_loading: optional boolean or null`

              Defer loading for this member. Must resolve to the same value on every enabled member of the toolset.

            - `enabled: optional boolean or null`

              Whether this member is offered to the model. Default is per member, per the toolset's documentation. A member whose enabled resolves false is withheld from the served schema.

          - `left_mouse_up: optional BrowserLeftMouseUpConfig or null`

            `left_mouse_up`'s config overrides.

            - `defer_loading: optional boolean or null`

              Defer loading for this member. Must resolve to the same value on every enabled member of the toolset.

            - `enabled: optional boolean or null`

              Whether this member is offered to the model. Default is per member, per the toolset's documentation. A member whose enabled resolves false is withheld from the served schema.

          - `list_tabs: optional BrowserListTabsConfig or null`

            `list_tabs`'s config overrides.

            - `defer_loading: optional boolean or null`

              Defer loading for this member. Must resolve to the same value on every enabled member of the toolset.

            - `enabled: optional boolean or null`

              Whether this member is offered to the model. Default is per member, per the toolset's documentation. A member whose enabled resolves false is withheld from the served schema.

          - `middle_click: optional BrowserMiddleClickConfig or null`

            `middle_click`'s config overrides.

            - `defer_loading: optional boolean or null`

              Defer loading for this member. Must resolve to the same value on every enabled member of the toolset.

            - `enabled: optional boolean or null`

              Whether this member is offered to the model. Default is per member, per the toolset's documentation. A member whose enabled resolves false is withheld from the served schema.

          - `mouse_move: optional BrowserMouseMoveConfig or null`

            `mouse_move`'s config overrides.

            - `defer_loading: optional boolean or null`

              Defer loading for this member. Must resolve to the same value on every enabled member of the toolset.

            - `enabled: optional boolean or null`

              Whether this member is offered to the model. Default is per member, per the toolset's documentation. A member whose enabled resolves false is withheld from the served schema.

          - `navigate: optional BrowserNavigateConfig or null`

            `navigate`'s config overrides.

            - `defer_loading: optional boolean or null`

              Defer loading for this member. Must resolve to the same value on every enabled member of the toolset.

            - `enabled: optional boolean or null`

              Whether this member is offered to the model. Default is per member, per the toolset's documentation. A member whose enabled resolves false is withheld from the served schema.

          - `new_tab: optional BrowserNewTabConfig or null`

            `new_tab`'s config overrides.

            - `defer_loading: optional boolean or null`

              Defer loading for this member. Must resolve to the same value on every enabled member of the toolset.

            - `enabled: optional boolean or null`

              Whether this member is offered to the model. Default is per member, per the toolset's documentation. A member whose enabled resolves false is withheld from the served schema.

          - `read_console: optional BrowserReadConsoleConfig or null`

            `read_console`'s config overrides.

            - `defer_loading: optional boolean or null`

              Defer loading for this member. Must resolve to the same value on every enabled member of the toolset.

            - `enabled: optional boolean or null`

              Whether this member is offered to the model. Default is per member, per the toolset's documentation. A member whose enabled resolves false is withheld from the served schema.

          - `read_network: optional BrowserReadNetworkConfig or null`

            `read_network`'s config overrides.

            - `defer_loading: optional boolean or null`

              Defer loading for this member. Must resolve to the same value on every enabled member of the toolset.

            - `enabled: optional boolean or null`

              Whether this member is offered to the model. Default is per member, per the toolset's documentation. A member whose enabled resolves false is withheld from the served schema.

          - `read_page: optional BrowserReadPageConfig or null`

            `read_page`'s config overrides.

            - `defer_loading: optional boolean or null`

              Defer loading for this member. Must resolve to the same value on every enabled member of the toolset.

            - `enabled: optional boolean or null`

              Whether this member is offered to the model. Default is per member, per the toolset's documentation. A member whose enabled resolves false is withheld from the served schema.

          - `right_click: optional BrowserRightClickConfig or null`

            `right_click`'s config overrides.

            - `defer_loading: optional boolean or null`

              Defer loading for this member. Must resolve to the same value on every enabled member of the toolset.

            - `enabled: optional boolean or null`

              Whether this member is offered to the model. Default is per member, per the toolset's documentation. A member whose enabled resolves false is withheld from the served schema.

          - `screenshot: optional BrowserScreenshotConfig or null`

            `screenshot`'s config overrides.

            - `defer_loading: optional boolean or null`

              Defer loading for this member. Must resolve to the same value on every enabled member of the toolset.

            - `enabled: optional boolean or null`

              Whether this member is offered to the model. Default is per member, per the toolset's documentation. A member whose enabled resolves false is withheld from the served schema.

          - `scroll: optional BrowserScrollConfig or null`

            `scroll`'s config overrides.

            - `defer_loading: optional boolean or null`

              Defer loading for this member. Must resolve to the same value on every enabled member of the toolset.

            - `enabled: optional boolean or null`

              Whether this member is offered to the model. Default is per member, per the toolset's documentation. A member whose enabled resolves false is withheld from the served schema.

          - `scroll_to: optional BrowserScrollToConfig or null`

            `scroll_to`'s config overrides.

            - `defer_loading: optional boolean or null`

              Defer loading for this member. Must resolve to the same value on every enabled member of the toolset.

            - `enabled: optional boolean or null`

              Whether this member is offered to the model. Default is per member, per the toolset's documentation. A member whose enabled resolves false is withheld from the served schema.

          - `switch_tab: optional BrowserSwitchTabConfig or null`

            `switch_tab`'s config overrides.

            - `defer_loading: optional boolean or null`

              Defer loading for this member. Must resolve to the same value on every enabled member of the toolset.

            - `enabled: optional boolean or null`

              Whether this member is offered to the model. Default is per member, per the toolset's documentation. A member whose enabled resolves false is withheld from the served schema.

          - `triple_click: optional BrowserTripleClickConfig or null`

            `triple_click`'s config overrides.

            - `defer_loading: optional boolean or null`

              Defer loading for this member. Must resolve to the same value on every enabled member of the toolset.

            - `enabled: optional boolean or null`

              Whether this member is offered to the model. Default is per member, per the toolset's documentation. A member whose enabled resolves false is withheld from the served schema.

          - `wait: optional BrowserWaitConfig or null`

            `wait`'s config overrides.

            - `defer_loading: optional boolean or null`

              Defer loading for this member. Must resolve to the same value on every enabled member of the toolset.

            - `enabled: optional boolean or null`

              Whether this member is offered to the model. Default is per member, per the toolset's documentation. A member whose enabled resolves false is withheld from the served schema.

          - `zoom: optional BrowserZoomConfig or null`

            `zoom`'s config overrides.

            - `defer_loading: optional boolean or null`

              Defer loading for this member. Must resolve to the same value on every enabled member of the toolset.

            - `enabled: optional boolean or null`

              Whether this member is offered to the model. Default is per member, per the toolset's documentation. A member whose enabled resolves false is withheld from the served schema.

      - `MemoryTool20250818 object`

        - `type: "memory_20250818"`

        - `name: "memory"`

          Name of the tool.

          This is how the tool will be called by the model and in `tool_use` blocks.

        - `allowed_callers: optional array of "direct" or "code_execution_20250825" or "code_execution_20260120" or "code_execution_20260521"`

          - `"direct"`

          - `"code_execution_20250825"`

          - `"code_execution_20260120"`

          - `"code_execution_20260521"`

        - `cache_control: optional CacheControlEphemeral or null`

          Create a cache control breakpoint at this content block.

        - `defer_loading: optional boolean`

          If true, tool will not be included in initial system prompt. Only loaded when returned via tool_reference from tool search.

        - `input_examples: optional array of map[unknown]`

        - `strict: optional boolean`

          When true, guarantees schema validation on tool names and inputs

      - `ComputerToolset20260801 object`

        The computer toolset: a single `tools[]` entry (carrying no
        `name`) that declares the computer tool family. The model is
        served the family's tool with any members disabled via `configs`
        removed from its schema. Every member is enabled by default, zoom
        included. The single-tool options `display_number` and
        `enable_zoom` are not fields of a toolset entry — it carries only
        `type`, `configs`, and `cache_control`; zoom is controlled
        via `configs.zoom.enabled`.

        - `type: "computer_toolset_20260801"`

        - `cache_control: optional CacheControlEphemeral or null`

          Create a cache control breakpoint at this content block.

        - `configs: optional ComputerToolsetConfigs or null`

          Sparse per-member overrides, keyed by member name. Absent, null, and {} are equivalent; a member's defaults apply wherever its key is absent.

          - `type: optional ComputerTypeConfig or null`

            `type`'s config overrides.

            - `defer_loading: optional boolean or null`

              Defer loading for this member. Must resolve to the same value on every enabled member of the toolset.

            - `enabled: optional boolean or null`

              Whether this member is offered to the model. Default is per member, per the toolset's documentation. A member whose enabled resolves false is withheld from the served schema.

          - `cursor_position: optional ComputerCursorPositionConfig or null`

            `cursor_position`'s config overrides.

            - `defer_loading: optional boolean or null`

              Defer loading for this member. Must resolve to the same value on every enabled member of the toolset.

            - `enabled: optional boolean or null`

              Whether this member is offered to the model. Default is per member, per the toolset's documentation. A member whose enabled resolves false is withheld from the served schema.

          - `double_click: optional ComputerDoubleClickConfig or null`

            `double_click`'s config overrides.

            - `defer_loading: optional boolean or null`

              Defer loading for this member. Must resolve to the same value on every enabled member of the toolset.

            - `enabled: optional boolean or null`

              Whether this member is offered to the model. Default is per member, per the toolset's documentation. A member whose enabled resolves false is withheld from the served schema.

          - `hold_key: optional ComputerHoldKeyConfig or null`

            `hold_key`'s config overrides.

            - `defer_loading: optional boolean or null`

              Defer loading for this member. Must resolve to the same value on every enabled member of the toolset.

            - `enabled: optional boolean or null`

              Whether this member is offered to the model. Default is per member, per the toolset's documentation. A member whose enabled resolves false is withheld from the served schema.

          - `key: optional ComputerKeyConfig or null`

            `key`'s config overrides.

            - `defer_loading: optional boolean or null`

              Defer loading for this member. Must resolve to the same value on every enabled member of the toolset.

            - `enabled: optional boolean or null`

              Whether this member is offered to the model. Default is per member, per the toolset's documentation. A member whose enabled resolves false is withheld from the served schema.

          - `left_click: optional ComputerLeftClickConfig or null`

            `left_click`'s config overrides.

            - `defer_loading: optional boolean or null`

              Defer loading for this member. Must resolve to the same value on every enabled member of the toolset.

            - `enabled: optional boolean or null`

              Whether this member is offered to the model. Default is per member, per the toolset's documentation. A member whose enabled resolves false is withheld from the served schema.

          - `left_click_drag: optional ComputerLeftClickDragConfig or null`

            `left_click_drag`'s config overrides.

            - `defer_loading: optional boolean or null`

              Defer loading for this member. Must resolve to the same value on every enabled member of the toolset.

            - `enabled: optional boolean or null`

              Whether this member is offered to the model. Default is per member, per the toolset's documentation. A member whose enabled resolves false is withheld from the served schema.

          - `left_mouse_down: optional ComputerLeftMouseDownConfig or null`

            `left_mouse_down`'s config overrides.

            - `defer_loading: optional boolean or null`

              Defer loading for this member. Must resolve to the same value on every enabled member of the toolset.

            - `enabled: optional boolean or null`

              Whether this member is offered to the model. Default is per member, per the toolset's documentation. A member whose enabled resolves false is withheld from the served schema.

          - `left_mouse_up: optional ComputerLeftMouseUpConfig or null`

            `left_mouse_up`'s config overrides.

            - `defer_loading: optional boolean or null`

              Defer loading for this member. Must resolve to the same value on every enabled member of the toolset.

            - `enabled: optional boolean or null`

              Whether this member is offered to the model. Default is per member, per the toolset's documentation. A member whose enabled resolves false is withheld from the served schema.

          - `middle_click: optional ComputerMiddleClickConfig or null`

            `middle_click`'s config overrides.

            - `defer_loading: optional boolean or null`

              Defer loading for this member. Must resolve to the same value on every enabled member of the toolset.

            - `enabled: optional boolean or null`

              Whether this member is offered to the model. Default is per member, per the toolset's documentation. A member whose enabled resolves false is withheld from the served schema.

          - `mouse_move: optional ComputerMouseMoveConfig or null`

            `mouse_move`'s config overrides.

            - `defer_loading: optional boolean or null`

              Defer loading for this member. Must resolve to the same value on every enabled member of the toolset.

            - `enabled: optional boolean or null`

              Whether this member is offered to the model. Default is per member, per the toolset's documentation. A member whose enabled resolves false is withheld from the served schema.

          - `right_click: optional ComputerRightClickConfig or null`

            `right_click`'s config overrides.

            - `defer_loading: optional boolean or null`

              Defer loading for this member. Must resolve to the same value on every enabled member of the toolset.

            - `enabled: optional boolean or null`

              Whether this member is offered to the model. Default is per member, per the toolset's documentation. A member whose enabled resolves false is withheld from the served schema.

          - `screenshot: optional ComputerScreenshotConfig or null`

            `screenshot`'s config overrides.

            - `defer_loading: optional boolean or null`

              Defer loading for this member. Must resolve to the same value on every enabled member of the toolset.

            - `enabled: optional boolean or null`

              Whether this member is offered to the model. Default is per member, per the toolset's documentation. A member whose enabled resolves false is withheld from the served schema.

          - `scroll: optional ComputerScrollConfig or null`

            `scroll`'s config overrides.

            - `defer_loading: optional boolean or null`

              Defer loading for this member. Must resolve to the same value on every enabled member of the toolset.

            - `enabled: optional boolean or null`

              Whether this member is offered to the model. Default is per member, per the toolset's documentation. A member whose enabled resolves false is withheld from the served schema.

          - `triple_click: optional ComputerTripleClickConfig or null`

            `triple_click`'s config overrides.

            - `defer_loading: optional boolean or null`

              Defer loading for this member. Must resolve to the same value on every enabled member of the toolset.

            - `enabled: optional boolean or null`

              Whether this member is offered to the model. Default is per member, per the toolset's documentation. A member whose enabled resolves false is withheld from the served schema.

          - `wait: optional ComputerWaitConfig or null`

            `wait`'s config overrides.

            - `defer_loading: optional boolean or null`

              Defer loading for this member. Must resolve to the same value on every enabled member of the toolset.

            - `enabled: optional boolean or null`

              Whether this member is offered to the model. Default is per member, per the toolset's documentation. A member whose enabled resolves false is withheld from the served schema.

          - `zoom: optional ComputerZoomConfig or null`

            `zoom`'s config overrides.

            - `defer_loading: optional boolean or null`

              Defer loading for this member. Must resolve to the same value on every enabled member of the toolset.

            - `enabled: optional boolean or null`

              Whether this member is offered to the model. Default is per member, per the toolset's documentation. A member whose enabled resolves false is withheld from the served schema.

      - `ToolTextEditor20250124 object`

        - `type: "text_editor_20250124"`

        - `name: "str_replace_editor"`

          Name of the tool.

          This is how the tool will be called by the model and in `tool_use` blocks.

        - `allowed_callers: optional array of "direct" or "code_execution_20250825" or "code_execution_20260120" or "code_execution_20260521"`

          - `"direct"`

          - `"code_execution_20250825"`

          - `"code_execution_20260120"`

          - `"code_execution_20260521"`

        - `cache_control: optional CacheControlEphemeral or null`

          Create a cache control breakpoint at this content block.

        - `defer_loading: optional boolean`

          If true, tool will not be included in initial system prompt. Only loaded when returned via tool_reference from tool search.

        - `input_examples: optional array of map[unknown]`

        - `strict: optional boolean`

          When true, guarantees schema validation on tool names and inputs

      - `ToolTextEditor20250429 object`

        - `type: "text_editor_20250429"`

        - `name: "str_replace_based_edit_tool"`

          Name of the tool.

          This is how the tool will be called by the model and in `tool_use` blocks.

        - `allowed_callers: optional array of "direct" or "code_execution_20250825" or "code_execution_20260120" or "code_execution_20260521"`

          - `"direct"`

          - `"code_execution_20250825"`

          - `"code_execution_20260120"`

          - `"code_execution_20260521"`

        - `cache_control: optional CacheControlEphemeral or null`

          Create a cache control breakpoint at this content block.

        - `defer_loading: optional boolean`

          If true, tool will not be included in initial system prompt. Only loaded when returned via tool_reference from tool search.

        - `input_examples: optional array of map[unknown]`

        - `strict: optional boolean`

          When true, guarantees schema validation on tool names and inputs

      - `ToolTextEditor20250728 object`

        - `type: "text_editor_20250728"`

        - `name: "str_replace_based_edit_tool"`

          Name of the tool.

          This is how the tool will be called by the model and in `tool_use` blocks.

        - `allowed_callers: optional array of "direct" or "code_execution_20250825" or "code_execution_20260120" or "code_execution_20260521"`

          - `"direct"`

          - `"code_execution_20250825"`

          - `"code_execution_20260120"`

          - `"code_execution_20260521"`

        - `cache_control: optional CacheControlEphemeral or null`

          Create a cache control breakpoint at this content block.

        - `defer_loading: optional boolean`

          If true, tool will not be included in initial system prompt. Only loaded when returned via tool_reference from tool search.

        - `input_examples: optional array of map[unknown]`

        - `max_characters: optional number or null`

          Maximum number of characters to display when viewing a file. If not specified, defaults to displaying the full file.

          minimum: 1

        - `strict: optional boolean`

          When true, guarantees schema validation on tool names and inputs

      - `WebSearchTool20250305 object`

        - `type: "web_search_20250305"`

        - `name: "web_search"`

          Name of the tool.

          This is how the tool will be called by the model and in `tool_use` blocks.

        - `allowed_callers: optional array of "direct" or "code_execution_20250825" or "code_execution_20260120" or "code_execution_20260521"`

          - `"direct"`

          - `"code_execution_20250825"`

          - `"code_execution_20260120"`

          - `"code_execution_20260521"`

        - `allowed_domains: optional array of string or null`

          If provided, only these domains will be included in results. Cannot be used alongside `blocked_domains`.

        - `blocked_domains: optional array of string or null`

          If provided, these domains will never appear in results. Cannot be used alongside `allowed_domains`.

        - `cache_control: optional CacheControlEphemeral or null`

          Create a cache control breakpoint at this content block.

        - `defer_loading: optional boolean`

          If true, tool will not be included in initial system prompt. Only loaded when returned via tool_reference from tool search.

        - `max_uses: optional number or null`

          Maximum number of times the tool can be used in the API request.

          minimum: 1

        - `strict: optional boolean`

          When true, guarantees schema validation on tool names and inputs

        - `user_location: optional UserLocation or null`

          Parameters for the user's location. Used to provide more relevant search results.

          - `type: "approximate"`

          - `city: optional string or null`

            The city of the user.

            minLength: 1, maxLength: 255

          - `country: optional string or null`

            The two letter [ISO country code](https://en.wikipedia.org/wiki/ISO_3166-1_alpha-2) of the user.

            minLength: 2, maxLength: 2

          - `region: optional string or null`

            The region of the user.

            minLength: 1, maxLength: 255

          - `timezone: optional string or null`

            The [IANA timezone](https://nodatime.org/TimeZones) of the user.

            minLength: 1, maxLength: 255

      - `WebFetchTool20250910 object`

        - `type: "web_fetch_20250910"`

        - `name: "web_fetch"`

          Name of the tool.

          This is how the tool will be called by the model and in `tool_use` blocks.

        - `allowed_callers: optional array of "direct" or "code_execution_20250825" or "code_execution_20260120" or "code_execution_20260521"`

          - `"direct"`

          - `"code_execution_20250825"`

          - `"code_execution_20260120"`

          - `"code_execution_20260521"`

        - `allowed_domains: optional array of string or null`

          List of domains to allow fetching from

        - `blocked_domains: optional array of string or null`

          List of domains to block fetching from

        - `cache_control: optional CacheControlEphemeral or null`

          Create a cache control breakpoint at this content block.

        - `citations: optional CitationsConfigParam or null`

          Citations configuration for fetched documents. Citations are disabled by default.

        - `defer_loading: optional boolean`

          If true, tool will not be included in initial system prompt. Only loaded when returned via tool_reference from tool search.

        - `max_content_tokens: optional number or null`

          Maximum number of tokens used by including web page text content in the context. The limit is approximate and does not apply to binary content such as PDFs.

          minimum: 1

        - `max_uses: optional number or null`

          Maximum number of times the tool can be used in the API request.

          minimum: 1

        - `strict: optional boolean`

          When true, guarantees schema validation on tool names and inputs

        - `url_sources: optional WebFetchURLSources or null`

          Which sources contribute to the set of URLs the tool may fetch. Omitted means every source.

          - `client_tool_results: optional WebFetchURLSourceAll or WebFetchURLSourceNone or WebFetchURLSourceOnly or WebFetchURLSourceExcept`

            Which client tools' results contribute fetchable URLs: "all", "none", or an only or except list of client tool names from tools[].

            - `WebFetchURLSourceAll object`

              The `url_sources` variant under which a source contributes in
              full: every result of the tool filter's source, or all user input.

              - `type: "all"`

            - `WebFetchURLSourceNone object`

              The `url_sources` variant under which a source contributes nothing:
              no result of the tool filter's source, or no user input.

              - `type: "none"`

            - `WebFetchURLSourceOnly object`

              The tool filter variant under which only the named tools' results
              contribute.

              - `type: "only"`

              - `tools: array of WebFetchURLSourceToolReference`

                - `type: "tool_reference"`

                - `name: string`

            - `WebFetchURLSourceExcept object`

              The tool filter variant under which every result but the named
              tools' contributes.

              - `type: "except"`

              - `tools: array of WebFetchURLSourceToolReference`

                - `type: "tool_reference"`

                - `name: string`

          - `server_tool_results: optional WebFetchURLSourceAll or WebFetchURLSourceNone or WebFetchURLSourceOnly or WebFetchURLSourceExcept`

            Which server tools' results contribute fetchable URLs: "all", "none", or an only or except list of server tool names from tools[]; only web_search and web_fetch results ever contribute.

            - `WebFetchURLSourceAll object`

              The `url_sources` variant under which a source contributes in
              full: every result of the tool filter's source, or all user input.

            - `WebFetchURLSourceNone object`

              The `url_sources` variant under which a source contributes nothing:
              no result of the tool filter's source, or no user input.

            - `WebFetchURLSourceOnly object`

              The tool filter variant under which only the named tools' results
              contribute.

            - `WebFetchURLSourceExcept object`

              The tool filter variant under which every result but the named
              tools' contributes.

          - `user_input: optional WebFetchURLSourceAll or WebFetchURLSourceNone`

            Whether URLs in user messages are fetchable: "all" or "none".

            - `WebFetchURLSourceAll object`

              The `url_sources` variant under which a source contributes in
              full: every result of the tool filter's source, or all user input.

            - `WebFetchURLSourceNone object`

              The `url_sources` variant under which a source contributes nothing:
              no result of the tool filter's source, or no user input.

      - `WebSearchTool20260209 object`

        - `type: "web_search_20260209"`

        - `name: "web_search"`

          Name of the tool.

          This is how the tool will be called by the model and in `tool_use` blocks.

        - `allowed_callers: optional array of "direct" or "code_execution_20250825" or "code_execution_20260120" or "code_execution_20260521"`

          - `"direct"`

          - `"code_execution_20250825"`

          - `"code_execution_20260120"`

          - `"code_execution_20260521"`

        - `allowed_domains: optional array of string or null`

          If provided, only these domains will be included in results. Cannot be used alongside `blocked_domains`.

        - `blocked_domains: optional array of string or null`

          If provided, these domains will never appear in results. Cannot be used alongside `allowed_domains`.

        - `cache_control: optional CacheControlEphemeral or null`

          Create a cache control breakpoint at this content block.

        - `defer_loading: optional boolean`

          If true, tool will not be included in initial system prompt. Only loaded when returned via tool_reference from tool search.

        - `max_uses: optional number or null`

          Maximum number of times the tool can be used in the API request.

          minimum: 1

        - `strict: optional boolean`

          When true, guarantees schema validation on tool names and inputs

        - `user_location: optional UserLocation or null`

          Parameters for the user's location. Used to provide more relevant search results.

      - `WebFetchTool20260209 object`

        - `type: "web_fetch_20260209"`

        - `name: "web_fetch"`

          Name of the tool.

          This is how the tool will be called by the model and in `tool_use` blocks.

        - `allowed_callers: optional array of "direct" or "code_execution_20250825" or "code_execution_20260120" or "code_execution_20260521"`

          - `"direct"`

          - `"code_execution_20250825"`

          - `"code_execution_20260120"`

          - `"code_execution_20260521"`

        - `allowed_domains: optional array of string or null`

          List of domains to allow fetching from

        - `blocked_domains: optional array of string or null`

          List of domains to block fetching from

        - `cache_control: optional CacheControlEphemeral or null`

          Create a cache control breakpoint at this content block.

        - `citations: optional CitationsConfigParam or null`

          Citations configuration for fetched documents. Citations are disabled by default.

        - `defer_loading: optional boolean`

          If true, tool will not be included in initial system prompt. Only loaded when returned via tool_reference from tool search.

        - `max_content_tokens: optional number or null`

          Maximum number of tokens used by including web page text content in the context. The limit is approximate and does not apply to binary content such as PDFs.

          minimum: 1

        - `max_uses: optional number or null`

          Maximum number of times the tool can be used in the API request.

          minimum: 1

        - `strict: optional boolean`

          When true, guarantees schema validation on tool names and inputs

        - `url_sources: optional WebFetchURLSources or null`

          Which sources contribute to the set of URLs the tool may fetch. Omitted means every source.

      - `WebFetchTool20260309 object`

        Web fetch tool with use_cache parameter for bypassing cached content.

        - `type: "web_fetch_20260309"`

        - `name: "web_fetch"`

          Name of the tool.

          This is how the tool will be called by the model and in `tool_use` blocks.

        - `allowed_callers: optional array of "direct" or "code_execution_20250825" or "code_execution_20260120" or "code_execution_20260521"`

          - `"direct"`

          - `"code_execution_20250825"`

          - `"code_execution_20260120"`

          - `"code_execution_20260521"`

        - `allowed_domains: optional array of string or null`

          List of domains to allow fetching from

        - `blocked_domains: optional array of string or null`

          List of domains to block fetching from

        - `cache_control: optional CacheControlEphemeral or null`

          Create a cache control breakpoint at this content block.

        - `citations: optional CitationsConfigParam or null`

          Citations configuration for fetched documents. Citations are disabled by default.

        - `defer_loading: optional boolean`

          If true, tool will not be included in initial system prompt. Only loaded when returned via tool_reference from tool search.

        - `max_content_tokens: optional number or null`

          Maximum number of tokens used by including web page text content in the context. The limit is approximate and does not apply to binary content such as PDFs.

          minimum: 1

        - `max_uses: optional number or null`

          Maximum number of times the tool can be used in the API request.

          minimum: 1

        - `strict: optional boolean`

          When true, guarantees schema validation on tool names and inputs

        - `url_sources: optional WebFetchURLSources or null`

          Which sources contribute to the set of URLs the tool may fetch. Omitted means every source.

        - `use_cache: optional boolean`

          Whether to use cached content. Set to false to bypass the cache and fetch fresh content. Only set to false when the user explicitly requests fresh content or when fetching rapidly-changing sources.

      - `WebSearchTool20260318 object`

        - `type: "web_search_20260318"`

        - `name: "web_search"`

          Name of the tool.

          This is how the tool will be called by the model and in `tool_use` blocks.

        - `allowed_callers: optional array of "direct" or "code_execution_20250825" or "code_execution_20260120" or "code_execution_20260521"`

          - `"direct"`

          - `"code_execution_20250825"`

          - `"code_execution_20260120"`

          - `"code_execution_20260521"`

        - `allowed_domains: optional array of string or null`

          If provided, only these domains will be included in results. Cannot be used alongside `blocked_domains`.

        - `blocked_domains: optional array of string or null`

          If provided, these domains will never appear in results. Cannot be used alongside `allowed_domains`.

        - `cache_control: optional CacheControlEphemeral or null`

          Create a cache control breakpoint at this content block.

        - `defer_loading: optional boolean`

          If true, tool will not be included in initial system prompt. Only loaded when returned via tool_reference from tool search.

        - `max_uses: optional number or null`

          Maximum number of times the tool can be used in the API request.

          minimum: 1

        - `response_inclusion: optional "full" or "excluded"`

          How this tool's result blocks appear in the API response when the result was consumed by a completed code_execution call in the same turn. 'full' returns the complete content (default). 'excluded' drops the nested server_tool_use and result block pair entirely. Results from direct calls, or from code_execution calls that paused before completing, are always returned in full so they can be sent back on the next turn.

          - `"full"`

          - `"excluded"`

        - `strict: optional boolean`

          When true, guarantees schema validation on tool names and inputs

        - `user_location: optional UserLocation or null`

          Parameters for the user's location. Used to provide more relevant search results.

      - `WebFetchTool20260318 object`

        - `type: "web_fetch_20260318"`

        - `name: "web_fetch"`

          Name of the tool.

          This is how the tool will be called by the model and in `tool_use` blocks.

        - `allowed_callers: optional array of "direct" or "code_execution_20250825" or "code_execution_20260120" or "code_execution_20260521"`

          - `"direct"`

          - `"code_execution_20250825"`

          - `"code_execution_20260120"`

          - `"code_execution_20260521"`

        - `allowed_domains: optional array of string or null`

          List of domains to allow fetching from

        - `blocked_domains: optional array of string or null`

          List of domains to block fetching from

        - `cache_control: optional CacheControlEphemeral or null`

          Create a cache control breakpoint at this content block.

        - `citations: optional CitationsConfigParam or null`

          Citations configuration for fetched documents. Citations are disabled by default.

        - `defer_loading: optional boolean`

          If true, tool will not be included in initial system prompt. Only loaded when returned via tool_reference from tool search.

        - `max_content_tokens: optional number or null`

          Maximum number of tokens used by including web page text content in the context. The limit is approximate and does not apply to binary content such as PDFs.

          minimum: 1

        - `max_uses: optional number or null`

          Maximum number of times the tool can be used in the API request.

          minimum: 1

        - `response_inclusion: optional "full" or "excluded"`

          How this tool's result blocks appear in the API response when the result was consumed by a completed code_execution call in the same turn. 'full' returns the complete content (default). 'excluded' drops the nested server_tool_use and result block pair entirely. Results from direct calls, or from code_execution calls that paused before completing, are always returned in full so they can be sent back on the next turn.

          - `"full"`

          - `"excluded"`

        - `strict: optional boolean`

          When true, guarantees schema validation on tool names and inputs

        - `url_sources: optional WebFetchURLSources or null`

          Which sources contribute to the set of URLs the tool may fetch. Omitted means every source.

        - `use_cache: optional boolean`

          Whether to use cached content. Set to false to bypass the cache and fetch fresh content. Only set to false when the user explicitly requests fresh content or when fetching rapidly-changing sources.

      - `ToolSearchToolBM25_20251119 object`

        - `type: "tool_search_tool_bm25_20251119" or "tool_search_tool_bm25"`

          - `"tool_search_tool_bm25_20251119"`

          - `"tool_search_tool_bm25"`

        - `name: "tool_search_tool_bm25"`

          Name of the tool.

          This is how the tool will be called by the model and in `tool_use` blocks.

        - `allowed_callers: optional array of "direct" or "code_execution_20250825" or "code_execution_20260120" or "code_execution_20260521"`

          - `"direct"`

          - `"code_execution_20250825"`

          - `"code_execution_20260120"`

          - `"code_execution_20260521"`

        - `cache_control: optional CacheControlEphemeral or null`

          Create a cache control breakpoint at this content block.

        - `defer_loading: optional boolean`

          If true, tool will not be included in initial system prompt. Only loaded when returned via tool_reference from tool search.

        - `strict: optional boolean`

          When true, guarantees schema validation on tool names and inputs

      - `ToolSearchToolRegex20251119 object`

        - `type: "tool_search_tool_regex_20251119" or "tool_search_tool_regex"`

          - `"tool_search_tool_regex_20251119"`

          - `"tool_search_tool_regex"`

        - `name: "tool_search_tool_regex"`

          Name of the tool.

          This is how the tool will be called by the model and in `tool_use` blocks.

        - `allowed_callers: optional array of "direct" or "code_execution_20250825" or "code_execution_20260120" or "code_execution_20260521"`

          - `"direct"`

          - `"code_execution_20250825"`

          - `"code_execution_20260120"`

          - `"code_execution_20260521"`

        - `cache_control: optional CacheControlEphemeral or null`

          Create a cache control breakpoint at this content block.

        - `defer_loading: optional boolean`

          If true, tool will not be included in initial system prompt. Only loaded when returned via tool_reference from tool search.

        - `strict: optional boolean`

          When true, guarantees schema validation on tool names and inputs

      - `WaitTool20261101 object`

        The tool that the model calls when it has nothing to do until a running
        tool call has a result.

        Declare it from the first request of a conversation, so that `tools` does not
        change midway. A request must declare it once `messages` holds a `tool_result`
        whose `status` is `running`, or a later result for the same call.

        The API does not wait. After a `wait` call, send your next request when a
        result is ready, or when any `timeout_seconds` in the `wait` call's input or
        your `max_wait_seconds` has passed. In that request, answer the `wait` call
        with a `tool_result` of its own, and send each ready result as a `tool_result`
        with the `tool_use_id` of the call that it belongs to.

        - `type: "wait_20261101"`

        - `name: "wait"`

          Name of the tool.

          This is how the tool will be called by the model and in `tool_use` blocks.

        - `cache_control: optional CacheControlEphemeral or null`

          Create a cache control breakpoint at this content block.

        - `max_wait_seconds: optional number`

          The longest that one wait may last, in seconds. The model is told this limit. The API does not enforce it, so your code must end the wait.

          minimum: 1, maximum: 86400

## Returns

- `MessageBatch object`

  - `type: "message_batch"`

    Object type.

    For Message Batches, this is always `"message_batch"`.

    default: message_batch

  - `id: string`

    Unique object identifier.

    The format and length of IDs may change over time.

  - `archived_at: string or null`

    RFC 3339 datetime string representing the time at which the Message Batch was archived and its results became unavailable.

    format: date-time

  - `cancel_initiated_at: string or null`

    RFC 3339 datetime string representing the time at which cancellation was initiated for the Message Batch. Specified only if cancellation was initiated.

    format: date-time

  - `created_at: string`

    RFC 3339 datetime string representing the time at which the Message Batch was created.

    format: date-time

  - `ended_at: string or null`

    RFC 3339 datetime string representing the time at which processing for the Message Batch ended. Specified only once processing ends.

    Processing ends when every request in a Message Batch has either succeeded, errored, canceled, or expired.

    format: date-time

  - `expires_at: string`

    RFC 3339 datetime string representing the time at which the Message Batch will expire and end processing, which is 24 hours after creation.

    format: date-time

  - `processing_status: "in_progress" or "canceling" or "ended"`

    Processing status of the Message Batch.

    - `"in_progress"`

    - `"canceling"`

    - `"ended"`

  - `request_counts: MessageBatchRequestCounts`

    Tallies requests within the Message Batch, categorized by their status.

    Requests start as `processing` and move to one of the other statuses only once processing of the entire batch ends. The sum of all values always matches the total number of requests in the batch.

    - `canceled: number`

      Number of requests in the Message Batch that have been canceled.

      This is zero until processing of the entire Message Batch has ended.

      default: 0

    - `errored: number`

      Number of requests in the Message Batch that encountered an error.

      This is zero until processing of the entire Message Batch has ended.

      default: 0

    - `expired: number`

      Number of requests in the Message Batch that have expired.

      This is zero until processing of the entire Message Batch has ended.

      default: 0

    - `processing: number`

      Number of requests in the Message Batch that are processing.

      default: 0

    - `succeeded: number`

      Number of requests in the Message Batch that have completed successfully.

      This is zero until processing of the entire Message Batch has ended.

      default: 0

  - `results_url: string or null`

    URL to a `.jsonl` file containing the results of the Message Batch requests. Specified only once processing ends.

    Results in the file are not guaranteed to be in the same order as requests. Use the `custom_id` field to match results to requests.

## Errors

Any method can also return the general [HTTP errors](https://platform.claude.com/docs/en/api/errors?sdk=http).

Each code below is the value of `error.details.error_code` in the response body.

- `claude_code_key_creator_not_member` (HTTP status 400)

  The API key belongs to the Claude Code workspace, and the user who created it is no longer a member of the organization or of that workspace.

- `cmek_key_disabled` (HTTP status 400)

  The workspace's customer-managed encryption key is disabled or revoked. Re-enable the key, then retry.

- `organization_on_hold` (HTTP status 400)

  Anthropic has disabled the organization for trust and safety reasons. An organization disabled for any other reason, such as billing, does not get this code. `appeal_url`, when present, is where the organization can appeal.

- `workspace_human_review_disabled` (HTTP status 400)

  The request's Workspace has Human Review turned off, and this operation is not available there. Use a Workspace with Human Review on.

- `linked_billing_required` (HTTP status 403)

  The organization can only send requests that are billed to a customer through Linked billing. This request doesn't bill a user profile, or it bills one that's linked to the organization itself. Set `billing_policy.bill_to` to `"user_profile"` and name the customer's user profile in the `anthropic-user-profile-id` header.

- `enforced_spend_limit_reached` (HTTP status 429)

  The organization has crossed the monthly API usage threshold of its API tier.

## Example

```bash
curl https://api.anthropic.com/v1/messages/batches \
    -H 'Content-Type: application/json' \
    -H 'anthropic-version: 2026-10-21' \
    -H "Authorization: Bearer $ANTHROPIC_API_KEY" \
    -d '{
          "requests": [
            {
              "custom_id": "my-custom-id-1",
              "params": {
                "max_tokens": 1024,
                "messages": [
                  {
                    "content": "Hello, world",
                    "role": "user"
                  }
                ],
                "model": "claude-opus-5-5"
              }
            }
          ]
        }'
```

### Response (200)

```json
{
  "id": "msgbatch_013Zva2CMHLNnXjNJJKqJ2EF",
  "archived_at": "2024-08-20T18:37:24.100435Z",
  "cancel_initiated_at": "2024-08-20T18:37:24.100435Z",
  "created_at": "2024-08-20T18:37:24.100435Z",
  "ended_at": "2024-08-20T18:37:24.100435Z",
  "expires_at": "2024-08-20T18:37:24.100435Z",
  "processing_status": "in_progress",
  "request_counts": {
    "canceled": 10,
    "errored": 30,
    "expired": 10,
    "processing": 100,
    "succeeded": 50
  },
  "results_url": "https://api.anthropic.com/v1/messages/batches/msgbatch_013Zva2CMHLNnXjNJJKqJ2EF/results",
  "type": "message_batch"
}
```

## Example (Claude Platform on AWS)

```bash
curl https://aws-external-anthropic.$AWS_REGION.api.aws/v1/messages/batches \
    -H 'Content-Type: application/json' \
    -H 'anthropic-version: 2026-10-21' \
    --aws-sigv4 "aws:amz:$AWS_REGION:aws-external-anthropic" \
    --user "$AWS_ACCESS_KEY_ID:$AWS_SECRET_ACCESS_KEY" \
    -H "x-amz-security-token: $AWS_SESSION_TOKEN" \
    -H "anthropic-workspace-id: $ANTHROPIC_AWS_WORKSPACE_ID" \
    -d '{
          "requests": [
            {
              "custom_id": "my-custom-id-1",
              "params": {
                "max_tokens": 1024,
                "messages": [
                  {
                    "content": "Hello, world",
                    "role": "user"
                  }
                ],
                "model": "claude-opus-5-5"
              }
            }
          ]
        }'
```

## Example (Google Cloud, Anthropic managed)

```bash
curl https://claude.googleapis.com/v1/projects/$ANTHROPIC_GOOGLE_CLOUD_PROJECT/locations/global/workspaces/$ANTHROPIC_GOOGLE_CLOUD_WORKSPACE_ID/invoke/v1/messages/batches \
    -H 'Content-Type: application/json' \
    -H 'anthropic-version: 2026-10-21' \
    -H "Authorization: Bearer $(gcloud auth application-default print-access-token)" \
    -d '{
          "requests": [
            {
              "custom_id": "my-custom-id-1",
              "params": {
                "max_tokens": 1024,
                "messages": [
                  {
                    "content": "Hello, world",
                    "role": "user"
                  }
                ],
                "model": "claude-opus-5-5"
              }
            }
          ]
        }'
```