---
title: Delete a Message Batch
url: https://platform.claude.com/docs/en/api/messages/batches/delete
---

# Delete a Message Batch

**DELETE** `/v1/messages/batches/{message_batch_id}`

Delete a Message Batch.

Message Batches can only be deleted once they've finished processing. If you'd like to delete an in-progress batch, you must first cancel it.

Learn more about the Message Batches API in our [user guide](https://platform.claude.com/docs/en/build-with-claude/batch-processing?sdk=http)

## Path parameters

- `message_batch_id: string`

  ID of the Message Batch.

## Headers

- `"anthropic-version": optional string`

  The version of the Claude API you want to use.

  Read more about versioning and our version history [here](https://platform.claude.com/docs/en/api/versioning?sdk=http).

- `"anthropic-workspace-id": optional string`

  Optional header to select the Workspace for this request. The value is a Workspace ID (for example, `wrkspc_011CZkZaBF1tNoB5wlCeusgy`).

  Only needed for credentials that can act on more than one Workspace. A credential that belongs to a specific Workspace may omit it; if sent, it must match that Workspace.

## Returns

- `DeletedMessageBatch object`

  - `type: "message_batch_deleted"`

    Deleted object type.

    For Message Batches, this is always `"message_batch_deleted"`.

    default: message_batch_deleted

  - `message_batch_id: string`

    ID of the Message Batch.

  - `id: string`

    **Deprecated**: Use `message_batch_id` instead; `id` always has the same value.

    ID of the Message Batch.

## Errors

Any method can also return the general [HTTP errors](https://platform.claude.com/docs/en/api/errors?sdk=http).

Each code below is the value of `error.details.error_code` in the response body.

- `claude_code_key_creator_not_member` (HTTP status 400)

  The API key belongs to the Claude Code workspace, and the user who created it is no longer a member of the organization or of that workspace.

- `organization_on_hold` (HTTP status 400)

  Anthropic has disabled the organization for trust and safety reasons. An organization disabled for any other reason, such as billing, does not get this code. `appeal_url`, when present, is where the organization can appeal.

## Example

```bash
curl https://api.anthropic.com/v1/messages/batches/$MESSAGE_BATCH_ID \
    -X DELETE \
    -H 'anthropic-version: 2026-10-21' \
    -H "Authorization: Bearer $ANTHROPIC_API_KEY"
```

### Response (200)

```json
{
  "id": "msgbatch_013Zva2CMHLNnXjNJJKqJ2EF",
  "message_batch_id": "msgbatch_013Zva2CMHLNnXjNJJKqJ2EF",
  "type": "message_batch_deleted"
}
```

## Example (Claude Platform on AWS)

```bash
curl https://aws-external-anthropic.$AWS_REGION.api.aws/v1/messages/batches/$MESSAGE_BATCH_ID \
    -X DELETE \
    -H 'anthropic-version: 2026-10-21' \
    --aws-sigv4 "aws:amz:$AWS_REGION:aws-external-anthropic" \
    --user "$AWS_ACCESS_KEY_ID:$AWS_SECRET_ACCESS_KEY" \
    -H "x-amz-security-token: $AWS_SESSION_TOKEN" \
    -H "anthropic-workspace-id: $ANTHROPIC_AWS_WORKSPACE_ID"
```

## Example (Google Cloud, Anthropic managed)

```bash
curl https://claude.googleapis.com/v1/projects/$ANTHROPIC_GOOGLE_CLOUD_PROJECT/locations/global/workspaces/$ANTHROPIC_GOOGLE_CLOUD_WORKSPACE_ID/invoke/v1/messages/batches/$MESSAGE_BATCH_ID \
    -X DELETE \
    -H 'anthropic-version: 2026-10-21' \
    -H "Authorization: Bearer $(gcloud auth application-default print-access-token)"
```