---
title: List Message Batches
url: https://platform.claude.com/docs/en/api/messages/batches/list
---

# List Message Batches

**GET** `/v1/messages/batches`

List all Message Batches within a Workspace. Most recently created batches are returned first.

Learn more about the Message Batches API in our [user guide](https://platform.claude.com/docs/en/build-with-claude/batch-processing?sdk=http)

## Query parameters

- `after_id: optional string`

  ID of the object to use as a cursor for pagination. When provided, returns the page of results immediately after this object.

- `before_id: optional string`

  ID of the object to use as a cursor for pagination. When provided, returns the page of results immediately before this object.

- `limit: optional number`

  Number of items to return per page.

  Defaults to `20`. Ranges from `1` to `1000`.

  default: 20, minimum: 1, maximum: 1000

## Headers

- `"anthropic-version": optional string`

  The version of the Claude API you want to use.

  Read more about versioning and our version history [here](https://platform.claude.com/docs/en/api/versioning?sdk=http).

- `"anthropic-workspace-id": optional string`

  Optional header to select the Workspace for this request. The value is a Workspace ID (for example, `wrkspc_011CZkZaBF1tNoB5wlCeusgy`).

  Only needed for credentials that can act on more than one Workspace. A credential that belongs to a specific Workspace may omit it; if sent, it must match that Workspace.

## Returns

- `data: array of MessageBatch`

  - `type: "message_batch"`

    Object type.

    For Message Batches, this is always `"message_batch"`.

    default: message_batch

  - `id: string`

    Unique object identifier.

    The format and length of IDs may change over time.

  - `archived_at: string or null`

    RFC 3339 datetime string representing the time at which the Message Batch was archived and its results became unavailable.

    format: date-time

  - `cancel_initiated_at: string or null`

    RFC 3339 datetime string representing the time at which cancellation was initiated for the Message Batch. Specified only if cancellation was initiated.

    format: date-time

  - `created_at: string`

    RFC 3339 datetime string representing the time at which the Message Batch was created.

    format: date-time

  - `ended_at: string or null`

    RFC 3339 datetime string representing the time at which processing for the Message Batch ended. Specified only once processing ends.

    Processing ends when every request in a Message Batch has either succeeded, errored, canceled, or expired.

    format: date-time

  - `expires_at: string`

    RFC 3339 datetime string representing the time at which the Message Batch will expire and end processing, which is 24 hours after creation.

    format: date-time

  - `processing_status: "in_progress" or "canceling" or "ended"`

    Processing status of the Message Batch.

    - `"in_progress"`

    - `"canceling"`

    - `"ended"`

  - `request_counts: MessageBatchRequestCounts`

    Tallies requests within the Message Batch, categorized by their status.

    Requests start as `processing` and move to one of the other statuses only once processing of the entire batch ends. The sum of all values always matches the total number of requests in the batch.

    - `canceled: number`

      Number of requests in the Message Batch that have been canceled.

      This is zero until processing of the entire Message Batch has ended.

      default: 0

    - `errored: number`

      Number of requests in the Message Batch that encountered an error.

      This is zero until processing of the entire Message Batch has ended.

      default: 0

    - `expired: number`

      Number of requests in the Message Batch that have expired.

      This is zero until processing of the entire Message Batch has ended.

      default: 0

    - `processing: number`

      Number of requests in the Message Batch that are processing.

      default: 0

    - `succeeded: number`

      Number of requests in the Message Batch that have completed successfully.

      This is zero until processing of the entire Message Batch has ended.

      default: 0

  - `results_url: string or null`

    URL to a `.jsonl` file containing the results of the Message Batch requests. Specified only once processing ends.

    Results in the file are not guaranteed to be in the same order as requests. Use the `custom_id` field to match results to requests.

- `first_id: string or null`

  First ID in the `data` list. Can be used as the `before_id` for the previous page.

- `has_more: boolean`

  Indicates if there are more results in the requested page direction.

- `last_id: string or null`

  Last ID in the `data` list. Can be used as the `after_id` for the next page.

## Errors

Any method can also return the general [HTTP errors](https://platform.claude.com/docs/en/api/errors?sdk=http).

Each code below is the value of `error.details.error_code` in the response body.

- `claude_code_key_creator_not_member` (HTTP status 400)

  The API key belongs to the Claude Code workspace, and the user who created it is no longer a member of the organization or of that workspace.

- `organization_on_hold` (HTTP status 400)

  Anthropic has disabled the organization for trust and safety reasons. An organization disabled for any other reason, such as billing, does not get this code. `appeal_url`, when present, is where the organization can appeal.

## Example

```bash
curl https://api.anthropic.com/v1/messages/batches \
    -H 'anthropic-version: 2026-10-21' \
    -H "Authorization: Bearer $ANTHROPIC_API_KEY"
```

### Response (200)

```json
{
  "data": [
    {
      "id": "msgbatch_013Zva2CMHLNnXjNJJKqJ2EF",
      "archived_at": "2024-08-20T18:37:24.100435Z",
      "cancel_initiated_at": "2024-08-20T18:37:24.100435Z",
      "created_at": "2024-08-20T18:37:24.100435Z",
      "ended_at": "2024-08-20T18:37:24.100435Z",
      "expires_at": "2024-08-20T18:37:24.100435Z",
      "processing_status": "in_progress",
      "request_counts": {
        "canceled": 10,
        "errored": 30,
        "expired": 10,
        "processing": 100,
        "succeeded": 50
      },
      "results_url": "https://api.anthropic.com/v1/messages/batches/msgbatch_013Zva2CMHLNnXjNJJKqJ2EF/results",
      "type": "message_batch"
    }
  ],
  "first_id": "first_id",
  "has_more": true,
  "last_id": "last_id"
}
```

## Example (Claude Platform on AWS)

```bash
curl https://aws-external-anthropic.$AWS_REGION.api.aws/v1/messages/batches \
    -H 'anthropic-version: 2026-10-21' \
    --aws-sigv4 "aws:amz:$AWS_REGION:aws-external-anthropic" \
    --user "$AWS_ACCESS_KEY_ID:$AWS_SECRET_ACCESS_KEY" \
    -H "x-amz-security-token: $AWS_SESSION_TOKEN" \
    -H "anthropic-workspace-id: $ANTHROPIC_AWS_WORKSPACE_ID"
```

## Example (Google Cloud, Anthropic managed)

```bash
curl https://claude.googleapis.com/v1/projects/$ANTHROPIC_GOOGLE_CLOUD_PROJECT/locations/global/workspaces/$ANTHROPIC_GOOGLE_CLOUD_WORKSPACE_ID/invoke/v1/messages/batches \
    -H 'anthropic-version: 2026-10-21' \
    -H "Authorization: Bearer $(gcloud auth application-default print-access-token)"
```