---
title: Retrieve a Message Batch
url: https://platform.claude.com/docs/en/api/messages/batches/retrieve
---

# Retrieve a Message Batch

**GET** `/v1/messages/batches/{message_batch_id}`

This endpoint is idempotent and can be used to poll for Message Batch completion. To access the results of a Message Batch, make a request to the `results_url` field in the response.

Learn more about the Message Batches API in our [user guide](https://platform.claude.com/docs/en/build-with-claude/batch-processing?sdk=http)

## Path parameters

- `message_batch_id: string`

  ID of the Message Batch.

## Headers

- `"anthropic-version": optional string`

  The version of the Claude API you want to use.

  Read more about versioning and our version history [here](https://platform.claude.com/docs/en/api/versioning?sdk=http).

- `"anthropic-workspace-id": optional string`

  Optional header to select the Workspace for this request. The value is a Workspace ID (for example, `wrkspc_011CZkZaBF1tNoB5wlCeusgy`).

  Only needed for credentials that can act on more than one Workspace. A credential that belongs to a specific Workspace may omit it; if sent, it must match that Workspace.

## Returns

- `MessageBatch object`

  - `type: "message_batch"`

    Object type.

    For Message Batches, this is always `"message_batch"`.

    default: message_batch

  - `id: string`

    Unique object identifier.

    The format and length of IDs may change over time.

  - `archived_at: string or null`

    RFC 3339 datetime string representing the time at which the Message Batch was archived and its results became unavailable.

    format: date-time

  - `cancel_initiated_at: string or null`

    RFC 3339 datetime string representing the time at which cancellation was initiated for the Message Batch. Specified only if cancellation was initiated.

    format: date-time

  - `created_at: string`

    RFC 3339 datetime string representing the time at which the Message Batch was created.

    format: date-time

  - `ended_at: string or null`

    RFC 3339 datetime string representing the time at which processing for the Message Batch ended. Specified only once processing ends.

    Processing ends when every request in a Message Batch has either succeeded, errored, canceled, or expired.

    format: date-time

  - `expires_at: string`

    RFC 3339 datetime string representing the time at which the Message Batch will expire and end processing, which is 24 hours after creation.

    format: date-time

  - `processing_status: "in_progress" or "canceling" or "ended"`

    Processing status of the Message Batch.

    - `"in_progress"`

    - `"canceling"`

    - `"ended"`

  - `request_counts: MessageBatchRequestCounts`

    Tallies requests within the Message Batch, categorized by their status.

    Requests start as `processing` and move to one of the other statuses only once processing of the entire batch ends. The sum of all values always matches the total number of requests in the batch.

    - `canceled: number`

      Number of requests in the Message Batch that have been canceled.

      This is zero until processing of the entire Message Batch has ended.

      default: 0

    - `errored: number`

      Number of requests in the Message Batch that encountered an error.

      This is zero until processing of the entire Message Batch has ended.

      default: 0

    - `expired: number`

      Number of requests in the Message Batch that have expired.

      This is zero until processing of the entire Message Batch has ended.

      default: 0

    - `processing: number`

      Number of requests in the Message Batch that are processing.

      default: 0

    - `succeeded: number`

      Number of requests in the Message Batch that have completed successfully.

      This is zero until processing of the entire Message Batch has ended.

      default: 0

  - `results_url: string or null`

    URL to a `.jsonl` file containing the results of the Message Batch requests. Specified only once processing ends.

    Results in the file are not guaranteed to be in the same order as requests. Use the `custom_id` field to match results to requests.

## Errors

Any method can also return the general [HTTP errors](https://platform.claude.com/docs/en/api/errors?sdk=http).

Each code below is the value of `error.details.error_code` in the response body.

- `claude_code_key_creator_not_member` (HTTP status 400)

  The API key belongs to the Claude Code workspace, and the user who created it is no longer a member of the organization or of that workspace.

- `organization_on_hold` (HTTP status 400)

  Anthropic has disabled the organization for trust and safety reasons. An organization disabled for any other reason, such as billing, does not get this code. `appeal_url`, when present, is where the organization can appeal.

## Example

```bash
curl https://api.anthropic.com/v1/messages/batches/$MESSAGE_BATCH_ID \
    -H 'anthropic-version: 2026-10-21' \
    -H "Authorization: Bearer $ANTHROPIC_API_KEY"
```

### Response (200)

```json
{
  "id": "msgbatch_013Zva2CMHLNnXjNJJKqJ2EF",
  "archived_at": "2024-08-20T18:37:24.100435Z",
  "cancel_initiated_at": "2024-08-20T18:37:24.100435Z",
  "created_at": "2024-08-20T18:37:24.100435Z",
  "ended_at": "2024-08-20T18:37:24.100435Z",
  "expires_at": "2024-08-20T18:37:24.100435Z",
  "processing_status": "in_progress",
  "request_counts": {
    "canceled": 10,
    "errored": 30,
    "expired": 10,
    "processing": 100,
    "succeeded": 50
  },
  "results_url": "https://api.anthropic.com/v1/messages/batches/msgbatch_013Zva2CMHLNnXjNJJKqJ2EF/results",
  "type": "message_batch"
}
```

## Example (Claude Platform on AWS)

```bash
curl https://aws-external-anthropic.$AWS_REGION.api.aws/v1/messages/batches/$MESSAGE_BATCH_ID \
    -H 'anthropic-version: 2026-10-21' \
    --aws-sigv4 "aws:amz:$AWS_REGION:aws-external-anthropic" \
    --user "$AWS_ACCESS_KEY_ID:$AWS_SECRET_ACCESS_KEY" \
    -H "x-amz-security-token: $AWS_SESSION_TOKEN" \
    -H "anthropic-workspace-id: $ANTHROPIC_AWS_WORKSPACE_ID"
```

## Example (Google Cloud, Anthropic managed)

```bash
curl https://claude.googleapis.com/v1/projects/$ANTHROPIC_GOOGLE_CLOUD_PROJECT/locations/global/workspaces/$ANTHROPIC_GOOGLE_CLOUD_WORKSPACE_ID/invoke/v1/messages/batches/$MESSAGE_BATCH_ID \
    -H 'anthropic-version: 2026-10-21' \
    -H "Authorization: Bearer $(gcloud auth application-default print-access-token)"
```