---
title: Retrieve Message Batch results
url: https://platform.claude.com/docs/en/api/messages/batches/results
---

# Retrieve Message Batch results

**GET** `/v1/messages/batches/{message_batch_id}/results`

Streams the results of a Message Batch as a `.jsonl` file.

Each line in the file is a JSON object containing the result of a single request in the Message Batch. Results are not guaranteed to be in the same order as requests. Use the `custom_id` field to match results to requests.

Learn more about the Message Batches API in our [user guide](https://platform.claude.com/docs/en/build-with-claude/batch-processing?sdk=http)

## Path parameters

- `message_batch_id: string`

  ID of the Message Batch.

## Headers

- `"anthropic-version": optional string`

  The version of the Claude API you want to use.

  Read more about versioning and our version history [here](https://platform.claude.com/docs/en/api/versioning?sdk=http).

- `"anthropic-workspace-id": optional string`

  Optional header to select the Workspace for this request. The value is a Workspace ID (for example, `wrkspc_011CZkZaBF1tNoB5wlCeusgy`).

  Only needed for credentials that can act on more than one Workspace. A credential that belongs to a specific Workspace may omit it; if sent, it must match that Workspace.

## Returns

- `MessageBatchIndividualResponse object`

  This is a single line in the response `.jsonl` file and does not represent the response as a whole.

  - `custom_id: string`

    Developer-provided ID created for each request in a Message Batch. Useful for matching results to requests, as results may be given out of request order.

    Must be unique for each request within the Message Batch.

  - `result: MessageBatchResult`

    Processing result for this request.

    Contains a Message output if processing was successful, an error response if processing failed, or the reason why processing was not attempted, such as cancellation or expiration.

    - `MessageBatchSucceededResult object`

      - `type: "succeeded"`

        default: succeeded

      - `message: Message`

        - `type: "message"`

          Object type.

          For Messages, this is always `"message"`.

          default: message

        - `id: string`

          Unique object identifier.

          The format and length of IDs may change over time.

        - `container: Container or null`

          Information about the container used in this request.

          This will be non-null if a container tool (e.g. code execution) was used.

          - `id: string`

            Identifier for the container used in this request

          - `expires_at: string`

            The time at which the container will expire.

            format: date-time

          - `skills: array of ContainerSkill or null`

            Skills loaded in the container

            - `type: "anthropic" or "custom"`

              Type of skill - either 'anthropic' (built-in) or 'custom' (user-defined)

              - `"anthropic"`

              - `"custom"`

            - `skill_id: string`

              Skill ID

              minLength: 1, maxLength: 64

            - `version: string`

              The resolved version: a skill version ID for custom skills.

              minLength: 1, maxLength: 64

        - `content: array of ContentBlock`

          Content generated by the model.

          This is an array of content blocks, each of which has a `type` that determines its shape.

          Example:

          ```json
          [{"type": "text", "text": "Hi, I'm Claude."}]
          ```

          If the request input `messages` ended with an `assistant` turn, then the response `content` will continue directly from that last turn. You can use this to constrain the model's output.

          For example, if the input `messages` were:

          ```json
          [
            {"role": "user", "content": "What's the Greek name for Sun? (A) Sol (B) Helios (C) Sun"},
            {"role": "assistant", "content": "The best answer is ("}
          ]
          ```

          Then the response `content` might be:

          ```json
          [{"type": "text", "text": "B)"}]
          ```

          - `TextBlock object`

            - `type: "text"`

              default: text

            - `citations: array of TextCitation or null`

              Citations supporting the text block.

              The type of citation returned will depend on the type of document being cited. Citing a PDF results in `page_location`, plain text results in `char_location`, and content document results in `content_block_location`.

              - `CitationCharLocation object`

                - `type: "char_location"`

                  default: char_location

                - `cited_text: string`

                - `document_index: number`

                  minimum: 0

                - `document_title: string or null`

                - `end_char_index: number`

                - `file_id: string or null`

                - `start_char_index: number`

                  minimum: 0

              - `CitationPageLocation object`

                - `type: "page_location"`

                  default: page_location

                - `cited_text: string`

                - `document_index: number`

                  minimum: 0

                - `document_title: string or null`

                - `end_page_number: number`

                - `file_id: string or null`

                - `start_page_number: number`

                  minimum: 1

              - `CitationContentBlockLocation object`

                - `type: "content_block_location"`

                  default: content_block_location

                - `cited_text: string`

                  The full text of the cited block range, concatenated.

                  Always equals the contents of `content[start_block_index:end_block_index]` joined together. The text block is the minimal citable unit; this field is never a substring of a single block. Not counted toward output tokens, and not counted toward input tokens when sent back in subsequent turns.

                - `document_index: number`

                  minimum: 0

                - `document_title: string or null`

                - `end_block_index: number`

                  Exclusive 0-based end index of the cited block range in the source's `content` array.

                  Always greater than `start_block_index`; a single-block citation has `end_block_index = start_block_index + 1`.

                - `file_id: string or null`

                - `start_block_index: number`

                  0-based index of the first cited block in the source's `content` array.

                  minimum: 0

              - `CitationsWebSearchResultLocation object`

                - `type: "web_search_result_location"`

                  default: web_search_result_location

                - `cited_text: string`

                - `encrypted_index: string`

                - `title: string or null`

                  maxLength: 512

                - `url: string`

              - `CitationsSearchResultLocation object`

                - `type: "search_result_location"`

                  default: search_result_location

                - `cited_text: string`

                  The full text of the cited block range, concatenated.

                  Always equals the contents of `content[start_block_index:end_block_index]` joined together. The text block is the minimal citable unit; this field is never a substring of a single block. Not counted toward output tokens, and not counted toward input tokens when sent back in subsequent turns.

                - `end_block_index: number`

                  Exclusive 0-based end index of the cited block range in the source's `content` array.

                  Always greater than `start_block_index`; a single-block citation has `end_block_index = start_block_index + 1`.

                - `search_result_index: number`

                  0-based index of the cited search result among all `search_result` content blocks in the request, in the order they appear across messages and tool results.

                  Counted separately from `document_index`; server-side web search results are not included in this count.

                  minimum: 0

                - `source: string`

                - `start_block_index: number`

                  0-based index of the first cited block in the source's `content` array.

                  minimum: 0

                - `title: string or null`

            - `text: string`

          - `ThinkingBlock object`

            - `type: "thinking"`

              default: thinking

            - `signature: string`

              A value used to verify that this thinking block was generated by Claude when it is passed back to the API.

              This is an opaque field and should not be interpreted or parsed. When passing thinking blocks back to the API (required when using tools with extended thinking), pass them back exactly as received, with this field intact.

              See [extended thinking](https://platform.claude.com/docs/en/build-with-claude/extended-thinking?sdk=http) for details.

            - `thinking: string`

              The text of Claude's thinking process for this block.

          - `RedactedThinkingBlock object`

            - `type: "redacted_thinking"`

              default: redacted_thinking

            - `data: string`

              The contents of this redacted thinking block, returned when portions of the model's thinking were safety-redacted. This field is opaque and encrypted, with no readable content.

              Pass `redacted_thinking` blocks back to the API unchanged when continuing a multi-turn conversation.

              See [extended thinking](https://platform.claude.com/docs/en/build-with-claude/extended-thinking?sdk=http#redacted-thinking-blocks) for details.

          - `ToolUseBlock object`

            - `type: "tool_use"`

              default: tool_use

            - `id: string`

              pattern: ^[a-zA-Z0-9_-]+$

            - `caller: DirectCaller or ServerToolCaller or ServerToolCaller20260120`

              default: {"type":"direct"}

              - `DirectCaller object`

                Tool invocation directly from the model.

                - `type: "direct"`

              - `ServerToolCaller object`

                Tool invocation generated by a server-side tool.

                - `type: "code_execution_20250825"`

                - `tool_id: string`

                  pattern: ^srvtoolu_[a-zA-Z0-9_]+$

              - `ServerToolCaller20260120 object`

                - `type: "code_execution_20260120"`

                - `tool_id: string`

                  pattern: ^srvtoolu_[a-zA-Z0-9_]+$

            - `input: map[unknown]`

            - `name: string`

              minLength: 1

            - `toolset_name: optional string or null`

              For a toolset member tool_use, the toolset family.

              minLength: 1, maxLength: 64, pattern: ^[a-zA-Z0-9_-]+$

          - `ServerToolUseBlock object`

            - `type: "server_tool_use"`

              default: server_tool_use

            - `id: string`

              pattern: ^srvtoolu_[a-zA-Z0-9_]+$

            - `caller: DirectCaller or ServerToolCaller or ServerToolCaller20260120`

              default: {"type":"direct"}

              - `DirectCaller object`

                Tool invocation directly from the model.

              - `ServerToolCaller object`

                Tool invocation generated by a server-side tool.

              - `ServerToolCaller20260120 object`

            - `input: map[unknown]`

            - `name: "web_search" or "web_fetch" or "code_execution" or 4 more`

              - `"web_search"`

              - `"web_fetch"`

              - `"code_execution"`

              - `"bash_code_execution"`

              - `"text_editor_code_execution"`

              - `"tool_search_tool_regex"`

              - `"tool_search_tool_bm25"`

          - `WebSearchToolResultBlock object`

            - `type: "web_search_tool_result"`

              default: web_search_tool_result

            - `caller: DirectCaller or ServerToolCaller or ServerToolCaller20260120`

              default: {"type":"direct"}

              - `DirectCaller object`

                Tool invocation directly from the model.

              - `ServerToolCaller object`

                Tool invocation generated by a server-side tool.

              - `ServerToolCaller20260120 object`

            - `content: WebSearchToolResultBlockContent`

              - `WebSearchToolResultErrorObject object`

                - `type: "web_search_tool_result_error"`

                  default: web_search_tool_result_error

                - `error_code: WebSearchToolResultErrorCode`

                  - `"invalid_tool_input"`

                  - `"unavailable"`

                  - `"max_uses_exceeded"`

                  - `"too_many_requests"`

                  - `"query_too_long"`

                  - `"request_too_large"`

              - `array of WebSearchResultBlock`

                - `type: "web_search_result"`

                  default: web_search_result

                - `encrypted_content: string`

                - `page_age: string or null`

                - `title: string`

                - `url: string`

            - `tool_use_id: string`

              pattern: ^srvtoolu_[a-zA-Z0-9_]+$

          - `WebFetchToolResultBlock object`

            - `type: "web_fetch_tool_result"`

              default: web_fetch_tool_result

            - `caller: DirectCaller or ServerToolCaller or ServerToolCaller20260120`

              default: {"type":"direct"}

              - `DirectCaller object`

                Tool invocation directly from the model.

              - `ServerToolCaller object`

                Tool invocation generated by a server-side tool.

              - `ServerToolCaller20260120 object`

            - `content: WebFetchToolResultErrorBlock or WebFetchBlock`

              - `WebFetchToolResultErrorBlock object`

                - `type: "web_fetch_tool_result_error"`

                  default: web_fetch_tool_result_error

                - `error_code: WebFetchToolResultErrorCode`

                  - `"invalid_tool_input"`

                  - `"url_too_long"`

                  - `"url_not_allowed"`

                  - `"url_not_in_prior_context"`

                  - `"url_not_accessible"`

                  - `"unsupported_content_type"`

                  - `"too_many_requests"`

                  - `"max_uses_exceeded"`

                  - `"unavailable"`

                  - `"content_too_large"`

              - `WebFetchBlock object`

                - `type: "web_fetch_result"`

                  default: web_fetch_result

                - `content: DocumentBlock`

                  - `type: "document"`

                    default: document

                  - `citations: CitationsConfig or null`

                    Citation configuration for the document

                    - `enabled: boolean`

                      default: false

                  - `source: Base64PDFSource or PlainTextSource`

                    - `Base64PDFSource object`

                      - `type: "base64"`

                      - `data: string`

                        format: byte

                      - `media_type: "application/pdf"`

                    - `PlainTextSource object`

                      - `type: "text"`

                      - `data: string`

                      - `media_type: "text/plain"`

                  - `title: string or null`

                    The title of the document

                - `retrieved_at: string or null`

                  ISO 8601 timestamp when the content was retrieved

                - `url: string`

                  Fetched content URL

            - `tool_use_id: string`

              pattern: ^srvtoolu_[a-zA-Z0-9_]+$

          - `CodeExecutionToolResultBlock object`

            - `type: "code_execution_tool_result"`

              default: code_execution_tool_result

            - `content: CodeExecutionToolResultBlockContent`

              - `CodeExecutionToolResultErrorObject object`

                - `type: "code_execution_tool_result_error"`

                  default: code_execution_tool_result_error

                - `error_code: CodeExecutionToolResultErrorCode`

                  - `"invalid_tool_input"`

                  - `"unavailable"`

                  - `"too_many_requests"`

                  - `"execution_time_exceeded"`

              - `CodeExecutionResultBlock object`

                - `type: "code_execution_result"`

                  default: code_execution_result

                - `content: array of CodeExecutionOutputBlock`

                  - `type: "code_execution_output"`

                    default: code_execution_output

                  - `file_id: string`

                - `return_code: number`

                - `stderr: string`

                - `stdout: string`

              - `EncryptedCodeExecutionResultBlock object`

                The output and exit code of Python code that Claude ran with the code execution tool, with standard output in encrypted form.

                The API returns this block in place of `code_execution_result` when the code called the web search tool.

                See the [programmatic tool calling guide](https://platform.claude.com/docs/en/agents-and-tools/tool-use/programmatic-tool-calling?sdk=http) to learn more about programmatic tool calling.

                - `type: "encrypted_code_execution_result"`

                  default: encrypted_code_execution_result

                - `content: array of CodeExecutionOutputBlock`

                  - `type: "code_execution_output"`

                    default: code_execution_output

                  - `file_id: string`

                - `encrypted_stdout: string`

                - `return_code: number`

                - `stderr: string`

            - `tool_use_id: string`

              pattern: ^srvtoolu_[a-zA-Z0-9_]+$

          - `BashCodeExecutionToolResultBlock object`

            - `type: "bash_code_execution_tool_result"`

              default: bash_code_execution_tool_result

            - `content: BashCodeExecutionToolResultErrorObject or BashCodeExecutionResultBlock`

              - `BashCodeExecutionToolResultErrorObject object`

                - `type: "bash_code_execution_tool_result_error"`

                  default: bash_code_execution_tool_result_error

                - `error_code: BashCodeExecutionToolResultErrorCode`

                  - `"invalid_tool_input"`

                  - `"unavailable"`

                  - `"too_many_requests"`

                  - `"execution_time_exceeded"`

                  - `"output_file_too_large"`

              - `BashCodeExecutionResultBlock object`

                - `type: "bash_code_execution_result"`

                  default: bash_code_execution_result

                - `content: array of BashCodeExecutionOutputBlock`

                  - `type: "bash_code_execution_output"`

                    default: bash_code_execution_output

                  - `file_id: string`

                - `return_code: number`

                - `stderr: string`

                - `stdout: string`

            - `tool_use_id: string`

              pattern: ^srvtoolu_[a-zA-Z0-9_]+$

          - `TextEditorCodeExecutionToolResultBlock object`

            - `type: "text_editor_code_execution_tool_result"`

              default: text_editor_code_execution_tool_result

            - `content: TextEditorCodeExecutionToolResultErrorObject or TextEditorCodeExecutionViewResultBlock or TextEditorCodeExecutionCreateResultBlock or TextEditorCodeExecutionStrReplaceResultBlock`

              - `TextEditorCodeExecutionToolResultErrorObject object`

                - `type: "text_editor_code_execution_tool_result_error"`

                  default: text_editor_code_execution_tool_result_error

                - `error_code: TextEditorCodeExecutionToolResultErrorCode`

                  - `"invalid_tool_input"`

                  - `"unavailable"`

                  - `"too_many_requests"`

                  - `"execution_time_exceeded"`

                  - `"file_not_found"`

                - `error_message: string or null`

              - `TextEditorCodeExecutionViewResultBlock object`

                - `type: "text_editor_code_execution_view_result"`

                  default: text_editor_code_execution_view_result

                - `content: string`

                - `file_type: "text" or "image" or "pdf"`

                  - `"text"`

                  - `"image"`

                  - `"pdf"`

                - `num_lines: number or null`

                - `start_line: number or null`

                - `total_lines: number or null`

              - `TextEditorCodeExecutionCreateResultBlock object`

                - `type: "text_editor_code_execution_create_result"`

                  default: text_editor_code_execution_create_result

                - `is_file_update: boolean`

              - `TextEditorCodeExecutionStrReplaceResultBlock object`

                - `type: "text_editor_code_execution_str_replace_result"`

                  default: text_editor_code_execution_str_replace_result

                - `lines: array of string or null`

                - `new_lines: number or null`

                - `new_start: number or null`

                - `old_lines: number or null`

                - `old_start: number or null`

            - `tool_use_id: string`

              pattern: ^srvtoolu_[a-zA-Z0-9_]+$

          - `ToolSearchToolResultBlock object`

            - `type: "tool_search_tool_result"`

              default: tool_search_tool_result

            - `content: ToolSearchToolResultErrorObject or ToolSearchToolSearchResultBlock`

              - `ToolSearchToolResultErrorObject object`

                - `type: "tool_search_tool_result_error"`

                  default: tool_search_tool_result_error

                - `error_code: ToolSearchToolResultErrorCode`

                  - `"invalid_tool_input"`

                  - `"unavailable"`

                  - `"too_many_requests"`

                  - `"execution_time_exceeded"`

                - `error_message: string or null`

              - `ToolSearchToolSearchResultBlock object`

                - `type: "tool_search_tool_search_result"`

                  default: tool_search_tool_search_result

                - `tool_references: array of ToolReferenceBlock`

                  - `type: "tool_reference"`

                    default: tool_reference

                  - `tool_name: string`

                    minLength: 1, maxLength: 256, pattern: ^[a-zA-Z0-9_-]{1,256}$

            - `tool_use_id: string`

              pattern: ^srvtoolu_[a-zA-Z0-9_]+$

          - `ContainerUploadBlock object`

            Response model for a file uploaded to the container.

            - `type: "container_upload"`

              default: container_upload

            - `file_id: string`

        - `diagnostics: Diagnostics or null`

          Request-level diagnostics. `null` when the request did not supply `diagnostics`, or when it did and no prompt-cache divergence was detected.

          - `cache_miss_reason: CacheMissReason or null`

            Explains why the prompt cache could not fully reuse the prefix from the request identified by `diagnostics.previous_message_id`. `null` means diagnosis is still pending — the response was serialized before the background comparison completed.

            - `CacheMissModelChanged object`

              A `cache_miss_reason` for a request whose `model` or `speed` differs from the previous request's.

              See the [cache diagnostics guide](https://platform.claude.com/docs/en/build-with-claude/cache-diagnostics?sdk=http#cache-miss-reason-types) to learn what to change for each reason.

              - `type: "model_changed"`

                default: model_changed

              - `cache_missed_input_tokens: number`

                Approximate number of input tokens that would have been read from cache had the prefix matched the previous request.

            - `CacheMissSystemChanged object`

              A `cache_miss_reason` for a request whose `system` differs from the previous request's.

              See the [cache diagnostics guide](https://platform.claude.com/docs/en/build-with-claude/cache-diagnostics?sdk=http#cache-miss-reason-types) to learn what to change for each reason.

              - `type: "system_changed"`

                default: system_changed

              - `cache_missed_input_tokens: number`

                Approximate number of input tokens that would have been read from cache had the prefix matched the previous request.

            - `CacheMissToolsChanged object`

              A `cache_miss_reason` for a request whose `tools` differ from the previous request's, for example because tools were added, removed, or reordered.

              See the [cache diagnostics guide](https://platform.claude.com/docs/en/build-with-claude/cache-diagnostics?sdk=http#cache-miss-reason-types) to learn what to change for each reason.

              - `type: "tools_changed"`

                default: tools_changed

              - `cache_missed_input_tokens: number`

                Approximate number of input tokens that would have been read from cache had the prefix matched the previous request.

            - `CacheMissMessagesChanged object`

              A `cache_miss_reason` for a request whose `messages` differ from the previous request's in an earlier entry, instead of only having entries appended. The `model`, `system`, and `tools` match.

              See the [cache diagnostics guide](https://platform.claude.com/docs/en/build-with-claude/cache-diagnostics?sdk=http#cache-miss-reason-types) to learn what to change for each reason.

              - `type: "messages_changed"`

                default: messages_changed

              - `cache_missed_input_tokens: number`

                Approximate number of input tokens that would have been read from cache had the prefix matched the previous request.

            - `CacheMissPreviousMessageNotFound object`

              A `cache_miss_reason` for when the API doesn't have a stored record of the request that `diagnostics.previous_message_id` references.

              This doesn't mean that this request changed.

              See the [cache diagnostics guide](https://platform.claude.com/docs/en/build-with-claude/cache-diagnostics?sdk=http#cache-miss-reason-types) to learn what to change for each reason.

              - `type: "previous_message_not_found"`

                default: previous_message_not_found

            - `CacheMissUnavailable object`

              A `cache_miss_reason` for when the API can't give a diagnosis. The request itself was processed normally.

              This includes a request whose `model`, `system`, and `tools` match the previous request's but whose other prompt-affecting parameters, such as `thinking` or `tool_choice`, differ.

              See the [cache diagnostics guide](https://platform.claude.com/docs/en/build-with-claude/cache-diagnostics?sdk=http#cache-miss-reason-types) to learn what to change for each reason.

              - `type: "unavailable"`

                default: unavailable

        - `model: Model`

          The model that will complete your prompt.

          See [models](https://docs.anthropic.com/en/docs/models-overview) for additional details and options.

          - `"claude-opus-5-6"`

            Powerful intelligence for coding, knowledge work, and long-running agents

          - `"claude-sonnet-5-6"`

            Efficient model for coding and agents

          - `"claude-fable-5-2"`

            Built for the most ambitious work in coding, enterprise workflows, and the sciences

          - `"claude-mythos-5-2"`

            Built for the most demanding cybersecurity and life sciences research, available through verification programs

          - `"claude-haiku-5-5"`

            Fastest model for high-volume, real-time tasks

          - `"claude-sonnet-5-5"`

            Efficient model for coding and agents

          - `"claude-fable-5-1"`

            Frontier intelligence for ambitious tasks across coding, scientific discovery, and enterprise workflows

          - `"claude-opus-5-5"`

            Powerful intelligence for coding, knowledge work, and long-running agents

          - `"claude-mythos-5-1"`

            Our most capable model for cybersecurity and biology research, available through trusted access programs

          - `"claude-sonnet-5"`

            Efficient model for coding and agents

          - `"claude-fable-5"`

            Next generation of intelligence for the hardest knowledge work and coding problems

          - `"claude-mythos-5"`

            Most capable model for cybersecurity and biology research

          - `"claude-opus-5"`

            Powerful intelligence for long-running agents and coding

          - `"claude-opus-4-8"`

            Powerful intelligence for long-running agents and coding

          - `"claude-opus-4-7"`

            Powerful intelligence for long-running agents and coding

          - `"claude-opus-4-6"`

            Powerful intelligence for long-running agents and coding

          - `"claude-sonnet-4-6"`

            Best combination of speed and intelligence

          - `"claude-haiku-4-5"`

          - `"claude-haiku-4-5-20251001"`

          - `"claude-opus-4-5"`

            **Deprecated**: Will reach end-of-life on January 22, 2027. Please migrate to claude-opus-5-5. Visit https://docs.anthropic.com/en/docs/resources/model-deprecations for more information.

            Powerful intelligence for long-running agents and coding

          - `"claude-opus-4-5-20251101"`

            **Deprecated**: Will reach end-of-life on January 22, 2027. Please migrate to claude-opus-5-5. Visit https://docs.anthropic.com/en/docs/resources/model-deprecations for more information.

            Powerful intelligence for long-running agents and coding

          - `string`

        - `role: "assistant"`

          Conversational role of the generated message.

          This will always be `"assistant"`.

          default: assistant

        - `stop_details: RefusalStopDetails or null`

          Structured information about why model output stopped.

          This is `null` when the `stop_reason` has no additional detail to report.

          - `type: "refusal"`

            default: refusal

          - `category: "cyber" or "bio" or "frontier_llm" or 3 more or null`

            The policy category that triggered the refusal.

            `null` when the refusal doesn't map to a named category.

            - `"cyber"`

              The request could enable cyber harm, such as malware or exploit development. Benign cybersecurity work can also trigger this category.

            - `"bio"`

              The request could enable biological harm, such as dangerous lab methods. Beneficial life sciences work can also trigger this category.

            - `"frontier_llm"`

              The request may involve work that could speed up frontier AI development. Adjacent AI research work can also trigger this category.

            - `"reasoning_extraction"`

              The request asks the model to reproduce its internal reasoning in the response text. To get reasoning in a structured form instead, use [adaptive thinking](https://platform.claude.com/docs/en/build-with-claude/adaptive-thinking?sdk=http).

            - `"general_harms"`

              The request could be related to an area that was determined as harmful. Benign work might sometimes trigger this category.

            - `"cryptanalysis"`

              The request could help with research aimed at breaking widely used cryptography deployed in real-world systems, including legacy or deprecated schemes, or at solving the math problems that this cryptography relies on. Benign math and cybersecurity work can also trigger this category.

          - `explanation: string or null`

            Human-readable explanation of the refusal.

            This text is not guaranteed to be stable. `null` when no explanation is available for the category.

        - `stop_reason: StopReason or null`

          The reason the response stopped.

          Possible values:

          * `"end_turn"`: The model reached a natural stopping point.
          * `"max_tokens"`: The response reached your `max_tokens` limit or the model's maximum.
          * `"stop_sequence"`: The model generated one of your `stop_sequences`.
          * `"tool_use"`: The model called one or more tools.
          * `"pause_turn"`: The API paused a long-running turn. To continue, send the response back as-is in another request.
          * `"refusal"`: Streaming classifiers intervened to handle a possible policy violation.
          * `"model_context_window_exceeded"`: The model reached its context window limit.
          * `"schema_enforcement_failed"`: The model's output didn't match the schema of your output format or strict tool. Discard the response, and don't run its tool calls.

          This value is null only in the `message_start` event of a streaming response.

          - `"end_turn"`

          - `"max_tokens"`

          - `"stop_sequence"`

          - `"tool_use"`

          - `"pause_turn"`

          - `"refusal"`

          - `"model_context_window_exceeded"`

          - `"schema_enforcement_failed"`

        - `stop_sequence: string or null`

          Which custom stop sequence was generated, if any.

          This value will be a non-null string if one of your custom stop sequences was generated.

        - `usage: Usage`

          Billing and rate-limit usage.

          Anthropic's API bills and rate-limits by token counts, as tokens represent the underlying cost to our systems.

          Under the hood, the API transforms requests into a format suitable for the model. The model's output then goes through a parsing stage before becoming an API response. As a result, the token counts in `usage` will not match one-to-one with the exact visible content of an API request or response.

          For example, `output_tokens` will be non-zero, even for an empty string response from Claude.

          Total input tokens in a request is the summation of `input_tokens`, `cache_creation_input_tokens`, and `cache_read_input_tokens`.

          - `cache_creation: CacheCreation or null`

            Breakdown of cached tokens by TTL

            - `ephemeral_1h_input_tokens: number`

              The number of input tokens used to create the 1 hour cache entry.

              default: 0, minimum: 0

            - `ephemeral_5m_input_tokens: number`

              The number of input tokens used to create the 5 minute cache entry.

              default: 0, minimum: 0

          - `cache_creation_input_tokens: number or null`

            The number of input tokens used to create the cache entry.

            minimum: 0

          - `cache_read_input_tokens: number or null`

            The number of input tokens read from the cache.

            minimum: 0

          - `inference_geo: string or null`

            The geographic region where inference was performed for this request.

          - `input_tokens: number`

            The number of input tokens which were used.

            minimum: 0

          - `output_tokens: number`

            The number of output tokens which were used.

            minimum: 0

          - `output_tokens_details: OutputTokensDetails or null`

            Breakdown of output tokens by category.

            `output_tokens` remains the inclusive, authoritative total used for billing.
            This object provides a read-only decomposition for observability — for example,
            how many of the billed output tokens were spent on internal reasoning that may
            have been summarized before being returned to you.

            - `thinking_tokens: number`

              Number of output tokens the model generated as internal reasoning, including
              the thinking-block delimiter tokens.

              Reflects the raw reasoning the model produced, not the (possibly shorter)
              summarized thinking text returned in the response body. It may differ from the model's exact
              generation count by a small number of tokens. Always ≤ `output_tokens`;
              `output_tokens - thinking_tokens` approximates the non-reasoning output.

              default: 0, minimum: 0

          - `server_tool_use: ServerToolUsage or null`

            The number of server tool requests.

            - `web_fetch_requests: number`

              The number of web fetch tool requests.

              default: 0, minimum: 0

            - `web_search_requests: number`

              The number of web search tool requests.

              default: 0, minimum: 0

          - `service_tier: "standard" or "priority" or "batch" or null`

            If the request used the priority, standard, or batch tier.

            - `"standard"`

            - `"priority"`

            - `"batch"`

          - `speed: "standard" or "fast" or null`

            The inference speed mode used for this request.

            - `"standard"`

            - `"fast"`

    - `MessageBatchErroredResult object`

      - `type: "errored"`

        default: errored

      - `error: ErrorResponse`

        - `type: "error"`

          default: error

        - `error: ErrorObject`

          - `InvalidRequestErrorObject object`

            - `type: "invalid_request_error"`

              The broad category of the error.

              default: invalid_request_error

            - `message: string`

              A human-readable explanation of the error. Its wording can change, so don't match on it.

              default: Invalid request

          - `AuthenticationErrorObject object`

            - `type: "authentication_error"`

              The broad category of the error.

              default: authentication_error

            - `message: string`

              A human-readable explanation of the error. Its wording can change, so don't match on it.

              default: Authentication error

          - `BillingErrorObject object`

            - `type: "billing_error"`

              The broad category of the error.

              default: billing_error

            - `message: string`

              A human-readable explanation of the error. Its wording can change, so don't match on it.

              default: Billing error

          - `PermissionErrorObject object`

            - `type: "permission_error"`

              The broad category of the error.

              default: permission_error

            - `message: string`

              A human-readable explanation of the error. Its wording can change, so don't match on it.

              default: Permission denied

          - `NotFoundErrorObject object`

            - `type: "not_found_error"`

              The broad category of the error.

              default: not_found_error

            - `message: string`

              A human-readable explanation of the error. Its wording can change, so don't match on it.

              default: Not found

          - `RateLimitErrorObject object`

            - `type: "rate_limit_error"`

              The broad category of the error.

              default: rate_limit_error

            - `message: string`

              A human-readable explanation of the error. Its wording can change, so don't match on it.

              default: Rate limited

          - `GatewayTimeoutErrorObject object`

            - `type: "timeout_error"`

              The broad category of the error.

              default: timeout_error

            - `message: string`

              A human-readable explanation of the error. Its wording can change, so don't match on it.

              default: Request timeout

          - `APIErrorObject object`

            - `type: "api_error"`

              The broad category of the error.

              default: api_error

            - `message: string`

              A human-readable explanation of the error. Its wording can change, so don't match on it.

              default: Internal server error

          - `OverloadedErrorObject object`

            - `type: "overloaded_error"`

              The broad category of the error.

              default: overloaded_error

            - `message: string`

              A human-readable explanation of the error. Its wording can change, so don't match on it.

              default: Overloaded

        - `request_id: string or null`

    - `MessageBatchCanceledResult object`

      - `type: "canceled"`

        default: canceled

    - `MessageBatchExpiredResult object`

      - `type: "expired"`

        default: expired

## Errors

Any method can also return the general [HTTP errors](https://platform.claude.com/docs/en/api/errors?sdk=http).

Each code below is the value of `error.details.error_code` in the response body.

- `claude_code_key_creator_not_member` (HTTP status 400)

  The API key belongs to the Claude Code workspace, and the user who created it is no longer a member of the organization or of that workspace.

- `cmek_key_disabled` (HTTP status 400)

  The workspace's customer-managed encryption key is disabled or revoked. Re-enable the key, then retry.

- `organization_on_hold` (HTTP status 400)

  Anthropic has disabled the organization for trust and safety reasons. An organization disabled for any other reason, such as billing, does not get this code. `appeal_url`, when present, is where the organization can appeal.

## Example

```bash
curl https://api.anthropic.com/v1/messages/batches/$MESSAGE_BATCH_ID/results \
    -H 'anthropic-version: 2026-10-21' \
    -H "Authorization: Bearer $ANTHROPIC_API_KEY"
```

## Example (Claude Platform on AWS)

```bash
curl https://aws-external-anthropic.$AWS_REGION.api.aws/v1/messages/batches/$MESSAGE_BATCH_ID/results \
    -H 'anthropic-version: 2026-10-21' \
    --aws-sigv4 "aws:amz:$AWS_REGION:aws-external-anthropic" \
    --user "$AWS_ACCESS_KEY_ID:$AWS_SECRET_ACCESS_KEY" \
    -H "x-amz-security-token: $AWS_SESSION_TOKEN" \
    -H "anthropic-workspace-id: $ANTHROPIC_AWS_WORKSPACE_ID"
```

## Example (Google Cloud, Anthropic managed)

```bash
curl https://claude.googleapis.com/v1/projects/$ANTHROPIC_GOOGLE_CLOUD_PROJECT/locations/global/workspaces/$ANTHROPIC_GOOGLE_CLOUD_WORKSPACE_ID/invoke/v1/messages/batches/$MESSAGE_BATCH_ID/results \
    -H 'anthropic-version: 2026-10-21' \
    -H "Authorization: Bearer $(gcloud auth application-default print-access-token)"
```